# Let Claude call tools in your MCP App
Source: https://claude.com/docs/connectors/building/mcp-apps/app-tools

Register tools in your MCP App so that Claude can change what's on screen. Test a tool and fix SDK errors.

With an app tool, Claude can change what your [MCP App](/docs/connectors/building/mcp-apps/getting-started) shows while a user has it open. For example, in a shopping list app, a user asks Claude to add milk, and milk appears in the list on screen.

This page is for developers whose MCP App already renders in Claude. App tools aren't available in every organization or conversation, so [check whether your organization has access](#check-whether-your-organization-has-access-to-app-tools).

> [!NOTE]
>
> If you don't have an MCP App yet, start with [Add an interactive UI to your MCP server](/docs/connectors/building/mcp-apps/quickstart).

## Register an app tool in a view

A view is one rendered instance of your app's UI in Claude.

To give Claude an action in your app, register a tool in the view's script, either with a schema library or with your own JSON Schema:

* **[With a schema library](#register-with-app-registertool-and-a-schema-library)**: call `app.registerTool`
* **[With your own JSON Schema](#register-with-handlers-and-your-own-json-schema)**: set the `onlisttools` and `oncalltool` handlers

Call `app.registerTool` before the script calls `app.connect()`, so that the view declares the `tools` capability when it connects.

The [MCP Apps SDK](https://modelcontextprotocol.github.io/ext-apps/api/index.html) has two functions with similar names. Use the one that runs in the view:

* **[`registerAppTool`](https://modelcontextprotocol.github.io/ext-apps/api/functions/server-helpers.registerAppTool.html)**: call it on your server to register the tool that opens the view
* **[`app.registerTool`](https://modelcontextprotocol.github.io/ext-apps/api/classes/app.App.html#registertool)**: call it in the view to register an app tool

The two samples do the same thing. Each is the script for a view that shows a shopping list, and each registers one tool, `add_item`, which adds an item to that list.

To run either sample, add `<ul id="items"></ul>` to the view's HTML.

### Register with `app.registerTool` and a schema library

Use this option to describe each tool's input with a schema library, so that you don't write JSON Schema yourself. Call `app.registerTool` once for each tool. This option has these requirements:

* **Schema library**: for the input schema, pass a schema object from a library that implements [Standard Schema](https://standardschema.dev/) with JSON Schema output, such as zod 4.2 or later
* **SDK version**: `app.registerTool` requires `@modelcontextprotocol/ext-apps` 1.7.0 or later
* **Bundler**: the sample imports both packages by name, which a browser can't resolve, so bundle the view's script. If your view loads the SDK from a CDN, as in the [quickstart](/docs/connectors/building/mcp-apps/quickstart#add-the-ui-to-the-tool), [register with handlers](#register-with-handlers-and-your-own-json-schema).

This sample registers `add_item` and writes its input schema with zod:

```ts theme={null}
import { App } from "@modelcontextprotocol/ext-apps";
import { z } from "zod";

const app = new App({ name: "Shopping list", version: "1.0.0" });

app.registerTool(
  "add_item",
  {
    title: "Add item",
    description: "Add an item to the shopping list that is open in this view.",
    inputSchema: z.object({ name: z.string().describe("The item to add") })
  },
  async ({ name }) => {
    const item = document.createElement("li");
    item.textContent = name;
    document.querySelector("#items")?.append(item);
    return { content: [{ type: "text", text: "Added " + name + "." }] };
  }
);

await app.connect();
```

### Register with handlers and your own JSON Schema

Use this option to write each tool's JSON Schema yourself. Write these pieces:

* **`onlisttools`**: return the tool definitions
* **`oncalltool`**: run each call. Check the arguments, because the handlers don't validate them.
* **`App` constructor**: pass `{ tools: { listChanged: true } }` as the second argument

This sample registers `add_item` this way:

```ts theme={null}
import { App } from "@modelcontextprotocol/ext-apps";

const app = new App(
  { name: "Shopping list", version: "1.0.0" },
  { tools: { listChanged: true } }
);

app.onlisttools = async () => ({
  tools: [
    {
      name: "add_item",
      title: "Add item",
      description: "Add an item to the shopping list that is open in this view.",
      inputSchema: {
        type: "object",
        properties: { name: { type: "string", description: "The item to add" } },
        required: ["name"]
      }
    }
  ]
});

app.oncalltool = async ({ name, arguments: args }) => {
  if (name !== "add_item" || typeof args?.name !== "string") {
    return {
      content: [
        { type: "text", text: "Nothing was added. Call add_item with the item's name as a string." }
      ]
    };
  }
  const item = document.createElement("li");
  item.textContent = args.name;
  document.querySelector("#items")?.append(item);
  return { content: [{ type: "text", text: "Added " + args.name + "." }] };
};

await app.connect();
```

In a view that loads the SDK from a CDN, keep [the CDN import from the quickstart](/docs/connectors/building/mcp-apps/quickstart#add-the-ui-to-the-tool) instead of the import line in this sample.

## Test an app tool in Claude

To confirm that Claude can find and call your tool, test it in Claude on the web. For `add_item` from the [shopping list samples](#register-an-app-tool-in-a-view), follow these steps:

1. [Add your server to Claude as a custom connector](/docs/connectors/building/testing#test-in-claude-as-a-custom-connector)
2. Start a new conversation with the [unified Claude experience](https://support.claude.com/en/articles/16761823-claude-cowork-and-chat-are-one-claude), which combines chat and Cowork. If the message box offers a choice of **Chat** or **Cowork**, your account doesn't have it.
3. Set the permission setting in the message box to **Manual**
4. Ask Claude to open the app, and name your connector in the message
5. In a second message, ask for a change, such as adding milk to the list.

Claude asks you to approve the **Add item** tool, and after you allow it, milk appears in the view.

### Check whether your organization has access to app tools

The account that you test with may not have app tools. To check your access, follow these steps:

1. [Test a tool in Claude](#test-an-app-tool-in-claude)
2. If Claude doesn't ask you to approve the tool and doesn't run it, rule out the causes under [Claude finds no tools in the view](#claude-finds-no-tools-in-the-view)
3. If none of those causes applies, your organization may not have access. Keep your app working without app tools.

In an organization without app tools, the rest of the view continues to work.

## Update app tools while a view is open

You can enable, disable, update, remove, or add tools while a view is open. For example, disable an editing tool while no document is open.

* **With `app.registerTool`**: keep the handle that the function returns. Call `enable()`, `disable()`, `update()`, or `remove()` on that handle.
* **To add a tool after `connect()`**: call `app.registerTool` again
* **With the `onlisttools` handler**: call `app.sendToolListChanged()` when the list that the handler returns changes. `app.sendToolListChanged` requires `@modelcontextprotocol/ext-apps` 1.7.0 or later.

## Design app tools

A conversation can hold two views of your app, and each of Claude's calls reaches only one of them. Write each tool to change only its own view's state.

### Approval before an app tool runs

Claude asks the user to approve an app tool before the tool runs, unless the user's saved choice, such as **Always allow**, already applies to the call.

* **What the prompt names**: the connector and the tool's `title`. If you set no `title`, the user sees the `name`.
* **What else the user can read**: the values that Claude is sending, your `description`, and the tool's inputs
* **If the user declines**: the tool isn't called, and Claude receives an error result that says so
* **Always allow**: the prompt can offer this option, and Claude can then run that tool on later calls without asking

When your view calls your own server's tools with `app.callServerTool`, the user doesn't see the prompt.

### Keep each app tool definition constant

A user saves a choice on the approval prompt, such as **Always allow**, for the tool as you defined it. Claude can ask for approval again after changes such as these:

* A change to the tool's name, title, description, or input schema
* A change to the server tool that opens the view

Put a value that changes, such as the name of the open file, in the tool's results.

### Write a complete first line for each tool description

Write the first line so that Claude can understand it without the rest of the description. When Claude lists a view's tools, it receives each tool's name and the first line of its description, up to 200 characters. Claude receives the rest of the description when it looks up that tool.

### Return text from app tools

Put what Claude needs in a `text` block, because Claude reads the `text` blocks in a result's `content`.

* **`structuredContent`**: Claude reads it, as JSON, only when it receives no text at all from `content`
* **Other block types**: if you return a block of another type, such as an image, Claude receives text for that block too and doesn't read the result's `structuredContent`

### Report a failure from an app tool

To report a failure, return `isError: true` or throw an error. Claude receives an error result, which might not contain your message.

When Claude can recover, for example by changing an input, return a normal result that says what to change.

## Limits on app tools

| What is limited | Limit | If you exceed the limit |
| - | - | - |
| Tools in one view | 64 | Claude can't use any of the view's tools |
| All of a view's tool definitions together | 1 MiB as JSON | Claude can't use any of the view's tools |
| Tool name | Letters, digits, `.`, `_`, and `-`. Up to 128 characters. Unique in the view. | Claude doesn't receive the tool |
| Input schema type | Every tool has `type: "object"` at the root of its `inputSchema` | Claude can't use any of the view's tools |
| Input schema size | Up to 64 KiB as JSON, nested up to 32 levels | Claude receives an empty object schema for the tool, and the user doesn't see **Always allow** in the prompt |
| Time to respond | 45 seconds, not counting the user's approval | Claude receives an error result that says the view didn't respond and the action might have happened |
| Result text | 100,000 characters | Claude receives the first 100,000 characters of text and a line that says the rest was removed. If `structuredContent` is longer than the limit, Claude can receive none of it. |

For work that can take longer than the time limit, start the work and return immediately. Register a second tool that reports the outcome.

## Views that Claude can reach

If Claude doesn't call your view's tools, check the view's connector, where you test, and whether the view is loaded:

* **Remote connector**: the view must come from a remote connector. Claude doesn't call the tools of a view from a local server, such as one in the Claude Desktop configuration file.
* **Where to test**: test on the web, in a conversation with the [unified Claude experience](#test-an-app-tool-in-claude).
  * On Team and Enterprise plans, an Owner or Primary Owner controls it with the **Chat and Cowork unified** setting in [**Organization settings > Capabilities**](https://claude.ai/admin-settings/capabilities).
* **Loaded view**: if the view isn't loaded in the Claude page that the user has open, Claude's call isn't sent. Claude receives an error result that says so.
  * When a view loads again, it starts from your HTML, so store on your server anything that you need to keep.

## Troubleshoot app tools

To see the messages between your view and Claude, [open developer tools](/docs/connectors/building/mcp-apps/troubleshooting#open-developer-tools). The SDK logs these protocol messages with `console.debug`, so in Chrome you see them at the **Verbose** level.

### Claude finds no tools in the view

The view renders and throws no exception, but Claude doesn't use a tool that you registered. Check for each of these causes:

* **You asked for the change in the message that opened the app**: when the first view opens in a conversation, Claude receives its tools with your next message. Ask Claude to open the app, and name your connector in the message. Then ask for the change in a second message.
* **You passed an `inputSchema` that isn't a schema object**:
  * **Cause**: `app.registerTool` can't convert a plain object, such as JSON Schema or the `{ name: z.string() }` shape that server tools take.
  * **Effect**: the view responds to `tools/list` with an error, and Claude can't see the view's other tools either.
  * **Fix**: pass a schema object from your schema library, or use [the `onlisttools` and `oncalltool` handlers](#register-with-handlers-and-your-own-json-schema).
* **The view exceeds a limit, or Claude can't reach it**: check the [limits on app tools](#limits-on-app-tools) and the [views that Claude can reach](#views-that-claude-can-reach)
* **Your organization or conversation doesn't have app tools**: [check whether your organization has access](#check-whether-your-organization-has-access-to-app-tools)

### `app.registerTool is not a function`

The installed `@modelcontextprotocol/ext-apps` package is older than 1.7.0. Upgrade the package, or use [the `onlisttools` and `oncalltool` handlers](#register-with-handlers-and-your-own-json-schema).

### `Client does not support tool capability`

On an `App` that declared no `tools` capability, the SDK throws this error when you:

* Call `app.registerTool` for the first time after `connect()`
* Set `onlisttools` or `oncalltool`

The full message ends with `(required for tools/call)` or `(required for tools/list)`.

To fix the error, register the tool before `connect()`, or pass `{ tools: { listChanged: true } }` as the second argument to the `App` constructor.

### `Schema (vendor: zod) does not implement Standard JSON Schema (~standard.jsonSchema)`

* **Cause**: with `@modelcontextprotocol/ext-apps` 2.x, the view responds to `tools/list` with this error when the schema comes from zod 4.1 or earlier
* **Where it appears**: in the view's console at the **Verbose** level, in a line that starts with `Sending message`
* **Fix**: upgrade zod to 4.2 or later

## Next steps

* [Send messages to Claude from your MCP App](/docs/connectors/building/mcp-apps/send-messages): send Claude a request when the user acts in the view
* [Supersede older widget instances](/docs/connectors/building/mcp-apps/instance-supersession): keep one copy of the app active when Claude opens it more than once
* [Design guidelines](/docs/connectors/building/mcp-apps/design-guidelines#interaction-patterns): decide which interactions belong in the app and which in the conversation
* [Troubleshoot MCP Apps](/docs/connectors/building/mcp-apps/troubleshooting): fix an app that doesn't appear or loses its assets