# Design guidelines
Source: https://claude.com/docs/connectors/building/mcp-apps/design-guidelines

Design MCP Apps that feel native to Claude: display modes, mobile layout, visual style, interaction patterns, and the host's style variables.

MCP Apps are interactive interfaces that appear within Claude's conversational flow. These guidelines are for developers designing an MCP App's UI.

> [!NOTE]
>
> If you haven't built and connected an MCP App yet, see [Get started with MCP Apps](/docs/connectors/building/mcp-apps/getting-started).

Use the guidelines to [pick a display mode](#display-modes), [adapt to mobile](#mobile-guidelines), match Claude's [visual design](#visual-design) with the host's [style variables](#style-variables), and decide which [interactions](#interaction-patterns) belong in your app and which belong in chat.

> [!TIP]
>
> The [Figma UI kit](https://www.figma.com/community/file/1597641111449594397/mcp-apps-for-claude) has components and patterns to start from.

## Design for the conversation

Design your app as an extension of the conversation rather than a separate app that appears alongside it. Your app helps users accomplish meaningful tasks without breaking flow. These principles follow from that:

* **Conversational**: fit naturally into dialogue, and don't force users to learn new interaction patterns
* **Contextual**: use the arguments that Claude passes to your tool to inform what you display and when
* **Integrated**: inherit styling and conventions from the containing environment
* **Adaptive**: handle variable sizing, mobile viewports, and diverse accessibility needs gracefully

## Choose what to build as an MCP App

An MCP App works best for a task the user can finish inside the conversation. Good candidates include:

* Tasks that fit naturally into conversation, like data analysis, document review, or project coordination
* Communication and collaboration context, like message search results, conversation threads, or team member profiles
* Tasks with a clear start and end, like booking, ordering, or scheduling
* Information users can act on immediately
* Functionality that extends Claude's capabilities meaningfully

Avoid these patterns:

* Long-form or static content better suited for external viewing
* Complex multi-step workflows that exceed the display mode's scope
* Deep navigation such as drill-ins, breadcrumbs, or multiple views
* Nested scrolling, because inline cards should auto-fit content height
* Menus and popovers: dropdowns, context menus, and popover panels can get clipped by container boundaries or create z-index conflicts with the host UI, so prefer visible controls like segmented buttons, toggles, or inline options
* Chat inputs or conversational UI that replicate Claude's own features

## Display modes

> [!NOTE]
>
> The [side panel](#side-panel) isn't available in every organization or conversation. Where it isn't available, a fullscreen request from a click or key press in your app opens it full screen if Claude offers that mode. To check, see [Show your MCP App in the side panel or full screen](/docs/connectors/building/mcp-apps/display-modes).

An MCP App appears inline in the conversation as a card or a carousel, in a side panel beside the conversation, or full screen. Each placement suits different content and carries its own constraints. To declare and request display modes in code, see [Show your MCP App in the side panel or full screen](/docs/connectors/building/mcp-apps/display-modes).

### Inline card

An inline card is a compact component embedded directly in the conversation. Keep it focused. Use an inline card for:

* Status updates and confirmations
* Simple data displays or selections
* Brief summaries with optional expansion
* Quick actions that continue the conversation

![Inline card example showing a compact component](https://mintcdn.com/claude-ai/IPtAfld1XUBVOx8m/images/mcp-apps/inline-card-1.png?fit=max\&auto=format\&n=IPtAfld1XUBVOx8m\&q=85\&s=0c7825c89be73ad56d0a90e4c979401d)

![Inline card example showing a data display](https://mintcdn.com/claude-ai/IPtAfld1XUBVOx8m/images/mcp-apps/inline-card-2.png?fit=max\&auto=format\&n=IPtAfld1XUBVOx8m\&q=85\&s=344f114b1012838b4805b48d496201c0)

Inline cards have these constraints:

* Height auto-fits to content, with no nested scrolling
* At most 2 actions, placed at the bottom of the card
* At most 4-5 data points
* No drill-ins, breadcrumbs, or multiple views
* No menus or popovers, only visible controls

On mobile, inline cards render full-width within the conversation. Make every tap target at least 44pt, and adapt content to narrower viewports without horizontal scrolling.

![Inline card mobile examples](https://mintcdn.com/claude-ai/sLZLADaApRAVEV6C/images/mcp-apps/inline-card-mobile.png?fit=max\&auto=format\&n=sLZLADaApRAVEV6C\&q=85\&s=3d2afa48da4f1d31cce9c0bb91a18807)

### Inline carousel

An inline carousel shows items side by side for browsing options. Users swipe or scroll horizontally to explore. Use an inline carousel for:

* Product listings or search results
* Location or venue options
* Media galleries
* Any set of comparable items

![Inline carousel example showing browsable items](https://mintcdn.com/claude-ai/IPtAfld1XUBVOx8m/images/mcp-apps/inline-carousel-1.png?fit=max\&auto=format\&n=IPtAfld1XUBVOx8m\&q=85\&s=ef6b5615726ad25708ebdedf586226ae)

Inline carousels have these constraints:

* 3-8 items for scannability
* Each card has an image, a title, up to 3 lines of metadata, and an optional CTA
* 1 optional CTA per card
* Consistent card dimensions within a carousel
* Consistent visual hierarchy across cards

On mobile, carousel cards are optimized for horizontal swipe. Design for thumb reach by keeping primary actions in the lower portion of cards, and let the next card peek into view to signal that the row scrolls.

![Inline carousel mobile examples](https://mintcdn.com/claude-ai/sLZLADaApRAVEV6C/images/mcp-apps/inline-carousel-mobile.png?fit=max\&auto=format\&n=sLZLADaApRAVEV6C\&q=85\&s=2bf64edd4fdefe8a37188ca4f2f32f4e)

### Side panel

The side panel keeps your app open beside the conversation on web and desktop, so users can keep chatting while they watch the app update. Use the side panel for:

* Documents, boards, and maps that the user and Claude work on together
* Results the user refers to while they ask follow-up questions
* Editors and previews that change as the conversation goes on

The side panel has these constraints:

* By default, the panel opens at about half the width of the chat area, and users can resize it down to about 320px
* Your app reads the `fullscreen` display mode in the panel, as it does in full screen, so lay out by the container's size rather than by the mode
* Icon buttons at the top of the panel take users on to full screen or back to the conversation

### Full screen

Full screen mode gives complex interactions an immersive interface. The conversation composer can remain available, so that users continue talking to your app through Claude. Use full screen for:

* Data visualizations and dashboards
* Detailed analysis tools
* Document editing
* Content that benefits from focused attention
* Rich tasks requiring more space than inline allows

![Full screen mode example](https://mintcdn.com/claude-ai/IPtAfld1XUBVOx8m/images/mcp-apps/fullscreen-1.png?fit=max\&auto=format\&n=IPtAfld1XUBVOx8m\&q=85\&s=a4b491bb475bab8ed146c1bc953516ec)

![Full screen mode with data visualization](https://mintcdn.com/claude-ai/IPtAfld1XUBVOx8m/images/mcp-apps/fullscreen-2.png?fit=max\&auto=format\&n=IPtAfld1XUBVOx8m\&q=85\&s=8523c5ae46ab7492586044ff5fabea32)

Full screen mode has these constraints:

* Your app provides its own fullscreen button, and a close button appears in the native header bar
* Where the [side panel](#side-panel) is available, Claude also shows its own expand button above an inline app that supports `fullscreen` on web and desktop
* A fullscreen request from a click or key press in your app opens the side panel where there is one, and users go on to full screen from the panel
* The composer can stay visible, so design your UX to work with it
* No floating panels, so use collapsible sidebars, tabs, or pagination to disclose details

On mobile, your app fills the entire screen with the chat input and navigation bar overlaid on top, so keep critical UI within the safe area. Use the full viewport width, and support both portrait and landscape where it makes sense.

![Full screen mobile examples](https://mintcdn.com/claude-ai/sLZLADaApRAVEV6C/images/mcp-apps/fullscreen-mobile.png?fit=max\&auto=format\&n=sLZLADaApRAVEV6C\&q=85\&s=d2802346090fd1a7af6a1bdc1d7c3263)

## Mobile guidelines

MCP Apps on mobile follow the same principles as on web, but the constrained viewport and touch-based interaction require specific adaptations. On mobile, Claude renders apps in a native WebView, `WKWebView` on iOS and `WebView` on Android.

On Android, apps have no camera, microphone, or location access. On iOS, an app that requests the camera or the microphone in `_meta.ui.permissions` can use it after the user allows it. A view that Claude allows to embed a site [can't use either](/docs/connectors/building/mcp-apps/embedded-sites#device-features-in-views-that-embed-sites). Claude on mobile doesn't report these features in `app.getHostCapabilities()?.sandbox?.permissions`, so call the browser API, such as `getUserMedia()`, without checking that field, and handle a refusal.

### Host context for layout

The host passes layout hints to your app through `hostContext`. Apps always fill the container width, with no fixed breakpoints, so design responsively from 320px up to fullscreen using container queries and the `hostContext` CSS variables.

#### Safe areas

Render the interactive portion of your app inside the safe area so the mobile navigation bar and chat input don't obscure it and it respects the chat screen's content margins. The user can't interact with anything rendered outside the safe area, such as a button under the mobile navigation bar.

Read `hostContext.safeAreaInsets.{top, right, bottom, left}`, which are pixel values, and apply them as padding on your root container, or as `scroll-padding` on scroll-snap containers so items come to rest inside the visible region. Safe areas aren't mobile-specific: on web and desktop the composer can overlay the bottom of an inline app, so avoid placing interactive controls flush against any edge.

![Safe area insets in full screen mode on web and mobile](https://mintcdn.com/claude-ai/sLZLADaApRAVEV6C/images/mcp-apps/safe-area-fullscreen.png?fit=max\&auto=format\&n=sLZLADaApRAVEV6C\&q=85\&s=d789bcbba50a3bff53d677478421de30)

#### Borderless inline content

Set `_meta.ui.prefersBorder` to `true` or `false` to control whether your content renders with a border. If you don't set it, content renders borderless on web and bordered on mobile.

In borderless mode your content runs edge-to-edge with no host padding, so honoring `safeAreaInsets` becomes essential. The bordered card's built-in padding otherwise absorbs most of them. Borderless works well for carousels and other horizontally scrolling content that should bleed to the screen edges while in motion: apply `safeAreaInsets.left` and `.right` as `scroll-padding-inline` on the scroll container so items at rest sit clear of the device edges but can scroll underneath them.

![Safe area insets for borderless inline apps on mobile](https://mintcdn.com/claude-ai/sLZLADaApRAVEV6C/images/mcp-apps/safe-area-borderless-mobile.png?fit=max\&auto=format\&n=sLZLADaApRAVEV6C\&q=85\&s=9936d8064beb2fc37e39b10ab1e727a9)

### Declare supported display modes

Declare which modes your app supports through `appCapabilities.availableDisplayModes` in `ui/initialize`. The host responds with the modes it supports, and your app can request a switch with `ui/request-display-mode`. Claude offers `inline` and `fullscreen`. For the request, its result, and the size that Claude reports, see [Show your MCP App in the side panel or full screen](/docs/connectors/building/mcp-apps/display-modes).

### Content security policy

All external origins are blocked by default. Declare the origins each `ui://` resource needs through `_meta.ui.csp`. Put it on the content item that your `resources/read` handler returns, with the rest of the resource's `_meta.ui`. This `_meta` object declares one origin of each kind:

```json theme={null}
{
  "_meta": {
    "ui": {
      "csp": {
        "connectDomains": ["https://api.example.com"],
        "resourceDomains": ["https://cdn.example.com"],
        "frameDomains": ["https://editor.example.com"]
      }
    }
  }
}
```

Each field allows a different kind of request to the origins it lists:

* `connectDomains`: origins your app reaches with `fetch`, `XMLHttpRequest`, or a WebSocket
* `resourceDomains`: origins your app loads scripts, styles, images, fonts, media, and web workers from
* `frameDomains`: origins your app embeds in an `<iframe>`. Claude also has to allow these origins for your connector, as [Embed a website in an MCP App](/docs/connectors/building/mcp-apps/embedded-sites) explains.

Start each entry with its scheme, such as `https://` or `wss://`. In `connectDomains` and `resourceDomains`, Claude drops an entry it can't read and applies the rest. A request to a dropped origin fails with a Content Security Policy error in the browser console. If you set `baseUriDomains`, Claude ignores it and keeps the base URI on your app's own origin.

### Viewport and layout

* Design for variable widths, from a 320pt minimum up to tablet
* Respect safe areas on notched devices
* Use full-width layouts, without side margins that waste mobile screen space
* Let content reflow gracefully, and avoid fixed-width layouts

![Viewport and layout do's and don'ts](https://mintcdn.com/claude-ai/IPtAfld1XUBVOx8m/images/mcp-apps/mobile-viewport-layout.png?fit=max\&auto=format\&n=IPtAfld1XUBVOx8m\&q=85\&s=d2244b6ff7e2d6c5e7b2c36fd2d901ed)

### Touch targets

* Minimum tap target of 44 x 44pt, per the Apple HIG and Material guidelines
* Sufficient spacing between interactive elements to prevent mis-taps
* Larger, thumb-friendly buttons rather than small text links
* Primary actions within natural thumb reach, in the lower portion of the screen

![Touch target do's and don'ts](https://mintcdn.com/claude-ai/IPtAfld1XUBVOx8m/images/mcp-apps/mobile-touch-targets.png?fit=max\&auto=format\&n=IPtAfld1XUBVOx8m\&q=85\&s=95bd5b4393d85a67b74e894331d5f4b0)

### Scrolling and gestures

On mobile touch devices, the conversation view owns vertical scrolling. When your app is rendered inline, vertical pan gestures that start inside it go to the conversation scroll instead of to your content, so a tall widget can't trap the user. The host also caps inline height and clips content that exceeds it, so fit your inline app to its content height rather than relying on an internal vertical scroll container.

Horizontal gestures, such as swiping a carousel or panning a map, and taps work normally.

If your app needs its own vertically scrollable viewport, request fullscreen presentation with `ui/request-display-mode` instead of rendering inline, as described in [Full screen](#full-screen).

### Transitions

* Inline cards expand to fullscreen with a smooth transition
* Provide a clear visual affordance for expansion, such as a fullscreen button or tap-to-expand
* Closing fullscreen returns to the conversation at the same scroll position

![Transition from inline card to full screen](https://mintcdn.com/claude-ai/IPtAfld1XUBVOx8m/images/mcp-apps/mobile-transitions.png?fit=max\&auto=format\&n=IPtAfld1XUBVOx8m\&q=85\&s=343fe75a1428c1874568c10e02de9aa8)

### Dark mode

All views must support both light and dark themes. Use the host's style tokens, which adapt automatically, and never hardcode colors. Test both modes.

![Dark mode examples on mobile](https://mintcdn.com/claude-ai/IPtAfld1XUBVOx8m/images/mcp-apps/mobile-dark-mode.png?fit=max\&auto=format\&n=IPtAfld1XUBVOx8m\&q=85\&s=79df1abf42e75b052ad7c28ac71c4413)

### Loading states

Show skeleton screens while content loads, and match the layout structure of the final content so the swap is smooth. Avoid spinners for inline content, because skeletons feel more native.

![Loading state examples on mobile](https://mintcdn.com/claude-ai/IPtAfld1XUBVOx8m/images/mcp-apps/mobile-loading-states.png?fit=max\&auto=format\&n=IPtAfld1XUBVOx8m\&q=85\&s=9e7df0fa2294bbcbcc24bf079cbc5ff6)

## Visual design

MCP Apps should feel native to their environment while maintaining consistent visual hierarchy and accessibility standards. You can still express your brand through accent colors, custom controls, and content.

### Color

Use host tokens for all structural elements: backgrounds, text, borders, and icons. You can use your own brand colors for accents and identity, but the core UI should use the provided palette.

![Color token examples for light and dark mode](https://mintcdn.com/claude-ai/IPtAfld1XUBVOx8m/images/mcp-apps/color-tokens.png?fit=max\&auto=format\&n=IPtAfld1XUBVOx8m\&q=85\&s=173ce1948ae87b9e72b0854b5d27f4e1)

### Typography

Stick to the three-level size scale of heading, body, and caption, and the two weights of regular and emphasized. This creates clear hierarchy without visual noise.

![Typography scale examples](https://mintcdn.com/claude-ai/IPtAfld1XUBVOx8m/images/mcp-apps/typography.png?fit=max\&auto=format\&n=IPtAfld1XUBVOx8m\&q=85\&s=51ce152aab3d975ae57c5e5792dc6097)

> [!NOTE]
>
> The Figma Community File uses Anthropic Sans and Anthropic Serif. When your app runs inside Claude, the host client provides Anthropic Sans at runtime through style variables. For local development, [download and install the fonts](https://brand.anthropic.com/typography).

### Borders

Use a limited set of corner radii and border thicknesses to keep your app feeling native to the surrounding UI.

![Border radius examples](https://mintcdn.com/claude-ai/IPtAfld1XUBVOx8m/images/mcp-apps/borders.png?fit=max\&auto=format\&n=IPtAfld1XUBVOx8m\&q=85\&s=1755cc995399c9d6bf25a1405ff139f4)

### Icons

Use monochromatic, outlined icons that match the host's icon color tokens. Icons should support understanding rather than be essential to it.

![Icon style examples](https://mintcdn.com/claude-ai/IXMfN0TT8kfXbN6T/images/mcp-apps/icons.png?fit=max\&auto=format\&n=IXMfN0TT8kfXbN6T\&q=85\&s=1454f1f3e5e13107cbe543e8d6d617df)

### Declare an app icon for Claude

Claude can show an icon of your own for an MCP App, in place of your connector's icon or your listing's logo. The icon can appear in the title bar in the side panel and in full screen, and on the view's tab where the panel shows views as tabs. Where the app has an [entry point](/docs/connectors/building/mcp-apps/entry-points), the icon can also appear on the app's tile on the [**Artifacts**](https://claude.ai/artifacts) page. Declared icons aren't available in every organization or conversation.

Declare the icon in the `icons` list of your server's `serverInfo`, as an inline `data:` URI:

```ts theme={null}
import { readFileSync } from "node:fs";
import { McpServer } from "@modelcontextprotocol/sdk/server/mcp.js";

const icon = {
  src: `data:image/png;base64,${readFileSync("icon.png").toString("base64")}`,
  mimeType: "image/png",
};

const server = new McpServer({
  name: "board",
  version: "1.0.0",
  icons: [icon],
});
```

Your server's `initialize` result then holds the icon in `serverInfo.icons`.

These have to hold:

* **Source**: an inline `data:` URI in `src`. Claude doesn't fetch an icon from a URL. An `https:` entry for other clients can stay in the list, after the inline one
* **Format**: `data:image/png;base64,` or `data:image/jpeg;base64,`. Claude removes an inline SVG entry from `serverInfo`
* **Size**: keep the icon to 64 to 128 px and under 10 KB. Declare one inline icon in `serverInfo`, where the whole object, icons included, can take about 16,000 characters of JSON. Beyond that, Claude drops all of it
* **Connector**: the connector has a [Verified](/docs/connectors/verification#verified) listing, or it's a custom connector whose address matches no directory listing
* **Names**: the tool's [title](/docs/connectors/building/mcp-apps/entry-points#set-the-title-name-and-description-of-the-marked-tool), and a custom connector's name, leave out Claude's name and Anthropic's name

When no declared icon meets the requirements, Claude shows the listing's logo or the connector's icon, and shows no error. If your icon meets the requirements and doesn't appear, your organization may not have access, or the conversation may not offer it.

To give each app its own icon, add an `icons` list to the tool that opens the app, in your server's `tools/list` result. Claude uses the tool's icon before the server's. To check that the field is there, [list your server's tools](/docs/connectors/building/testing#validate-with-mcp-inspector).

Version 1 of the TypeScript SDK (`@modelcontextprotocol/sdk`), which the [quickstart](/docs/connectors/building/mcp-apps/quickstart) uses, doesn't send a tool's `icons` through `registerTool` or `registerAppTool`. With it, use `serverInfo`, which gives all your apps one icon, or answer `tools/list` yourself. Version 2 (`@modelcontextprotocol/server`) sends them through `registerTool`, and through `registerAppTool` in JavaScript.

### Spacing

Maintain generous padding and logical groupings. Balance information density with readability, adapting to viewport constraints.

### Accessibility

Your app must be usable by everyone. Maintain high contrast at WCAG AA minimum, support keyboard navigation, and provide text alternatives for visual content. Test with assistive technologies.

## Interaction patterns

Some interactions belong inside your app and others belong in Claude's chat input. Drawing that boundary correctly, revealing complexity progressively, and keeping controls visible make your app feel cohesive with the conversation.

### Decide between app and chat interactions

Handle these within your app:

* Direct manipulation like sliders, toggles, and selections
* Filtering or sorting data you're already displaying
* Expanding and collapsing content sections
* Confirming or executing a prepared action, such as "Mark complete," "Send," or "Save"
* Interacting with visualizations, like hover states or clicking data points

Push these to the chat input:

* Text entry and freeform input
* Follow-up questions or requests for clarification
* Requests to modify, refine, or redo something
* Navigation to different contexts or topics
* Anything that benefits from Claude's interpretation

If the interaction requires language understanding or generates a response from Claude, it goes through chat. If it's a direct UI action on content your app already controls, handle it in the app.

When your app loads again, it starts from your HTML, so store on your server anything that you need to keep.

### Reveal complexity progressively

Reveal complexity only when users need it. The inline card might show a summary, and fullscreen mode can offer the detailed view.

### Prefer visible controls over hidden menus

Prefer controls with visible options, such as segmented buttons, toggle chips, and inline tabs, over menus and dropdowns. Menus conflict with the host container and are harder to use on mobile.

## Style variables

MCP Apps automatically receive style variables from the host client. Reference these CSS custom properties to create interfaces that feel native to Claude. [Blend your MCP App with Claude's theme](/docs/connectors/building/mcp-apps/transparent-theming) shows how to apply them at runtime.

### Color tokens

Color tokens cover backgrounds, text, and borders, and semantic accent colors signal status. All tokens automatically adapt to light and dark mode.

| | Light mode | Dark mode |
| :- | :- | :- |
| **Background** | | |
| `color-background-primary` | `#FFFFFF` | `#30302E` |
| `color-background-secondary` | `#F5F4ED` | `#262624` |
| `color-background-tertiary` | `#FAF9F5` | `#141413` |
| `color-background-inverse` | `#141413` | `#FAF9F5` |
| `color-background-ghost` | `#FFFFFF (0%)` | `#30302E (0%)` |
| `color-background-info` | `#D6E4F6` | `#253E5F` |
| `color-background-danger` | `#F7ECEC` | `#602A28` |
| `color-background-success` | `#E9F1DC` | `#1B4614` |
| `color-background-warning` | `#F6EEDF` | `#483A0F` |
| `color-background-disabled` | `#FFFFFF (50%)` | `#30302E (50%)` |
| **Text** | | |
| `color-text-primary` | `#141413` | `#FAF9F5` |
| `color-text-secondary` | `#3D3D3A` | `#C2C0B6` |
| `color-text-tertiary` | `#73726C` | `#9C9A92` |
| `color-text-inverse` | `#FFFFFF` | `#141413` |
| `color-text-ghost` | `#73726C (50%)` | `#9C9A92 (50%)` |
| `color-text-info` | `#3266AD` | `#80AADD` |
| `color-text-danger` | `#7F2C28` | `#EE8884` |
| `color-text-success` | `#265B19` | `#7AB948` |
| `color-text-warning` | `#5A4815` | `#D1A041` |
| `color-text-disabled` | `#141413 (50%)` | `#FAF9F5 (50%)` |
| **Border** | | |
| `color-border-primary` | `#1F1E1D (40%)` | `#DEDCD1 (40%)` |
| `color-border-secondary` | `#1F1E1D (30%)` | `#DEDCD1 (30%)` |
| `color-border-tertiary` | `#1F1E1D (15%)` | `#DEDCD1 (15%)` |
| `color-border-inverse` | `#FFFFFF (30%)` | `#141413 (15%)` |
| `color-border-ghost` | `#1F1E1D (0%)` | `#DEDCD1 (0%)` |
| `color-border-info` | `#4682D5` | `#4682D5` |
| `color-border-danger` | `#A73D39` | `#CD5C58` |
| `color-border-success` | `#437426` | `#599130` |
| `color-border-warning` | `#805C1F` | `#A87829` |
| `color-border-disabled` | `#1F1E1D (10%)` | `#DEDCD1 (10%)` |
| **Ring** | | |
| `color-ring-primary` | `#141413 (70%)` | `#FAF9F5 (70%)` |
| `color-ring-secondary` | `#3D3D3A (70%)` | `#C2C0B6 (70%)` |
| `color-ring-inverse` | `#FFFFFF (70%)` | `#141413 (70%)` |
| `color-ring-info` | `#3266AD (50%)` | `#80AADD (50%)` |
| `color-ring-danger` | `#A73D39 (50%)` | `#CD5C58 (50%)` |
| `color-ring-success` | `#437426 (50%)` | `#599130 (50%)` |
| `color-ring-warning` | `#805C1F (50%)` | `#A87829 (50%)` |

### Typography tokens

Typography tokens include the font family, sizes, weights, and line heights.

| Family | |
| :- | :- |
| `font-sans` | `"Anthropic Sans, sans-serif"` |
| `font-mono` | `"ui-monospace, monospace"` |
| **Weight** | |
| `font-weight-normal` | `400` |
| `font-weight-medium` | `500` |
| `font-weight-semibold` | `600` |
| `font-weight-bold` | `700` |
| **Size** | |
| `font-text-xs-size` | `12px` |
| `font-text-sm-size` | `14px` |
| `font-text-md-size` | `16px` |
| `font-text-lg-size` | `20px` |
| `font-heading-xs-size` | `12px` |
| `font-heading-sm-size` | `14px` |
| `font-heading-md-size` | `16px` |
| `font-heading-lg-size` | `20px` |
| `font-heading-xl-size` | `24px` |
| `font-heading-2xl-size` | `28px` |
| `font-heading-3xl-size` | `36px` |
| **Line-height** | |
| `font-text-xs-line-height` | `1.4` |
| `font-text-sm-line-height` | `1.4` |
| `font-text-md-line-height` | `1.4` |
| `font-text-lg-line-height` | `1.25` |
| `font-heading-xs-line-height` | `1.4` |
| `font-heading-sm-line-height` | `1.4` |
| `font-heading-md-line-height` | `1.4` |
| `font-heading-lg-line-height` | `1.25` |
| `font-heading-xl-line-height` | `1.25` |
| `font-heading-2xl-line-height` | `1.1` |
| `font-heading-3xl-line-height` | `1` |

### Radius tokens

Radius tokens provide border radius values.

| Radius | |
| :- | :- |
| `border-radius-xs` | `4px` |
| `border-radius-sm` | `6px` |
| `border-radius-md` | `8px` |
| `border-radius-lg` | `10px` |
| `border-radius-xl` | `12px` |
| `border-radius-full` | `9999px` |

### Border width tokens

Border width tokens provide border width values.

| | |
| :- | :- |
| `border-width-regular` | `0.5px` |

### Shadow tokens

Shadow tokens provide drop-shadow values.

| | |
| :- | :- |
| `shadow-hairline` | `0 1px 2px 0 rgba(0, 0, 0, 0.05)` |
| `shadow-sm` | `0 1px 3px 0 rgba(0, 0, 0, 0.1), 0 1px 2px -1px rgba(0, 0, 0, 0.1)` |
| `shadow-md` | `0 4px 6px -1px rgba(0, 0, 0, 0.1), 0 2px 4px -2px rgba(0, 0, 0, 0.1)` |
| `shadow-lg` | `0 10px 15px -3px rgba(0, 0, 0, 0.1), 0 4px 6px -4px rgba(0, 0, 0, 0.1)` |

### Example usage

This CSS applies the host tokens to an app container, a card, and a button:

```css theme={null}
.my-app {
  background: var(--color-background-primary);
  color: var(--color-text-primary);
  font-size: var(--font-text-md-size);
  line-height: var(--font-text-md-line-height);
}

.card {
  background: var(--color-background-secondary);
  border-color: var(--color-border-primary);
  border-width: var(--border-width-regular);
  border-radius: var(--border-radius-md);
}

.button {
  background: var(--color-background-inverse);
  color: var(--color-text-inverse);
  font-weight: var(--font-weight-semibold);
  border-radius: var(--border-radius-md);
}
```

## Related resources

* [Blend your MCP App with Claude's theme](/docs/connectors/building/mcp-apps/transparent-theming): apply the style variables and keep your background transparent
* [Set `ui.domain` for Claude](/docs/connectors/building/mcp-apps/getting-started#set-ui-domain-for-claude): compute the sandbox origin Claude expects for your app
* [Submit a connector](/docs/connectors/building/submission#carousel-screenshots-for-mcp-apps): screenshot specifications for listing an MCP App in the directory