# Show your MCP App in the side panel or full screen
Source: https://claude.com/docs/connectors/building/mcp-apps/display-modes

Move your MCP App from the conversation to the side panel or full screen. Declare display modes, request a mode, and lay out by the size Claude reports.

When the conversation is too small for your [MCP App](/docs/connectors/building/mcp-apps/getting-started), Claude can show the app in a larger area. For example, a dashboard can stay open next to the conversation while the user continues to chat with Claude.

A view is one rendered instance of your app's UI in Claude. On the web and in Claude Desktop, Claude shows a view in these places:

* **The conversation**: the view appears inline
* **The side panel**: the view appears in a panel next to the conversation, and the conversation stays visible
* **Full screen**: the view fills the chat area

Claude reports the display mode `inline` for a view in the conversation. It reports `fullscreen` for a view in the side panel and for a view that is full screen.

The side panel isn't available in every organization or conversation, so [check whether your organization has the side panel](#check-whether-your-organization-has-the-side-panel). Outside that section, assume that the conversation has the side panel.

> [!NOTE]
>
> This page is for developers whose MCP App already renders in Claude. These tasks are described on other pages:
>
> * **Choosing a display mode for your content**: see [Design guidelines](/docs/connectors/building/mcp-apps/design-guidelines#display-modes)
> * **Designing for the mobile apps**: see [Mobile guidelines](/docs/connectors/building/mcp-apps/design-guidelines#mobile-guidelines)
> * **Fixing an app that doesn't render**: see [Troubleshoot MCP Apps](/docs/connectors/building/mcp-apps/troubleshooting)

## Declare the display modes that a view supports

In the view's script, pass the list of modes as `availableDisplayModes` in the second argument of the [`App`](https://modelcontextprotocol.github.io/ext-apps/api/classes/app.App.html) constructor. If your view works in both modes, list both, as in `{ availableDisplayModes: ["inline", "fullscreen"] }`.

* **No list**: Claude treats the view as supporting both modes
* **An empty list, or a list without `fullscreen`**: Claude shows no expand button above the view, and doesn't automatically move the view out of the conversation
* **`fullscreen` without `inline`**: a card appears in the conversation in place of the view.
  * When the user opens the view from the card, it opens in the side panel, or full screen where the panel can't open.
  * When Claude calls the tool, Claude also tries to open the view in the side panel without a click.
  * Behind its card, the view can stop running, such as when the user hasn't seen it yet or after it requests `inline`. When it loads again, it starts from your HTML.

If you list a value that the [MCP Apps SDK](https://modelcontextprotocol.github.io/ext-apps/api/index.html) doesn't define, such as `sidebar`, [the view doesn't start](#invalid-params-error-when-a-view-starts-or-requests-a-mode).

## Open a view in the side panel without a click

To ask Claude to open a view in the side panel without a click, set `preferredDisplayMode` to `fullscreen` on your server.

Put the field in `_meta.ui` of the view's `ui://` resource, on the content item in the `resources/read` result. This example shows that content item:

```json theme={null}
{
  "uri": "ui://example/home",
  "mimeType": "text/html;profile=mcp-app",
  "text": "<!DOCTYPE html>...",
  "_meta": { "ui": { "preferredDisplayMode": "fullscreen" } }
}
```

With the SDK, return this item in `contents` from the [read callback](/docs/connectors/building/mcp-apps/quickstart#add-the-ui-to-the-tool) that you pass to `registerAppResource()`.

To test the preference, start a new conversation and ask Claude to open your app. The view opens in the side panel, and its [`displayMode`](#lay-out-a-view-by-the-size-that-claude-reports) is `fullscreen`.

> [!NOTE]
>
> `preferredDisplayMode` is an extension to `_meta.ui`. It isn't part of the MCP Apps specification or the SDK's types, so don't expect other hosts to read it. The place where you declare it can change.

* **Timing**: Claude tries once to move the view, after the view has started and the tool call has returned without an error
* **Full screen**: a preference doesn't open the view full screen
* **If the view doesn't move**: check [why a view with a preference stays in the conversation](#a-view-with-preferreddisplaymode-stays-in-the-conversation)

## Request full screen from a click or key press

To let the user move your view out of the conversation, give the view a button that requests `fullscreen`. In the view's script, call [`requestDisplayMode`](https://modelcontextprotocol.github.io/ext-apps/api/classes/app.App.html#requestdisplaymode) with `fullscreen` directly inside a click or key handler.

* **With a recent click or key press in the view**: Claude opens the view in the side panel, where the mode is also `fullscreen`
* **Without one**: Claude refuses the request

To run this sample, add `<button id="expand">` to the view's HTML. Use `@modelcontextprotocol/ext-apps` 1.4.0 or later, which the `addEventListener` call requires.

The sample is the script for a view. It declares both modes, shows a button where Claude offers `fullscreen`, and applies a compact layout when the view is narrower than 600 pixels:

```ts theme={null}
import { App } from "@modelcontextprotocol/ext-apps";

const app = new App(
  { name: "example-app", version: "1.0.0" },
  { availableDisplayModes: ["inline", "fullscreen"] }
);
const expandButton = document.querySelector<HTMLButtonElement>("#expand")!;

function layOut() {
  const context = app.getHostContext();
  const size = context?.containerDimensions;
  const canExpand = context?.availableDisplayModes?.includes("fullscreen") ?? false;
  expandButton.hidden = !canExpand || context?.displayMode === "fullscreen";
  document.body.classList.toggle("compact", !!size && "width" in size && size.width < 600);
}

app.addEventListener("hostcontextchanged", layOut);
expandButton.addEventListener("click", async () => {
  const { mode } = await app.requestDisplayMode({ mode: "fullscreen" });
  console.log(`Claude set the display mode to ${mode}`);
});

await app.connect();
layOut();
```

To test the sample, click the button in Claude. The view moves to the side panel, the button disappears, and [the view's console](/docs/connectors/building/mcp-apps/troubleshooting#open-developer-tools) shows `Claude set the display mode to fullscreen`.

Where the side panel can't open, such as in a narrow window or a browser without `Element.moveBefore`, the view opens full screen if Claude offers that mode.

### Read the result of `requestDisplayMode`

When you call `requestDisplayMode`, the SDK sends a `ui/request-display-mode` request, and the call resolves with the mode that Claude set. The call also resolves when Claude refuses the request.

To find out whether Claude granted the request, compare the returned `mode` with the mode that you requested:

| Outcome | Returned `mode` | What happens to the view |
| - | - | - |
| Claude grants a `fullscreen` request | `fullscreen` | The view moves, and then receives host context changes with the new `displayMode` and size |
| Claude refuses the request | The view's existing mode | The view doesn't move |
| You request `fullscreen` from the side panel | `fullscreen` | The view stays in the side panel |
| You request a value that the SDK doesn't define | None | The promise rejects with an invalid params error |

To return a view that supports `inline` to the conversation, request `inline`. If Claude refuses a request, check [what a request needs](#the-returned-mode-differs-from-the-mode-that-you-requested).

## Lay out a view by the size that Claude reports

In the view's script, choose your layout from `hostContext.containerDimensions`, which gives the size of the view's container in pixels. `containerDimensions` has these fields in each mode:

* **In `fullscreen` mode**: `width` and `height`, once Claude has measured the container
* **In `inline` mode**: `width` and `maxHeight`

> [!NOTE]
>
> You can read the current mode from the `displayMode` field of the [host context](https://modelcontextprotocol.github.io/ext-apps/api/interfaces/app.McpUiHostContext.html), but the value is `fullscreen` in both the side panel and full screen.

Lay out again on each [`hostcontextchanged`](https://modelcontextprotocol.github.io/ext-apps/api/types/app.AppEventMap.html) event, as [the sample that requests full screen](#request-full-screen-from-a-click-or-key-press) does. The mode and the size both change during a view's life, for example when the user drags the panel's edge, moves the view to full screen, or narrows the window.

Design for these side panel widths:

* **Opening width**: about half the width of the chat area by default
* **Minimum width**: about 320 pixels

Keep controls within [`safeAreaInsets`](/docs/connectors/building/mcp-apps/design-guidelines#safe-areas). In the side panel, Claude reports an inset on the edge next to the conversation.

## Check whether your organization has the side panel

To check your access to the side panel, use a view that supports `fullscreen`:

1. Reload Claude on the web, or reload the main Claude Desktop window
2. Open your app in a conversation that has the [unified Claude experience](https://support.claude.com/en/articles/16761823-claude-cowork-and-chat-are-one-claude), which combines chat and Cowork. If the message box offers a choice of **Chat** or **Cowork**, your account doesn't have it.
3. Look for the expand button, an icon that Claude shows above an inline view. A user clicks it to open the view in the side panel, or full screen where the panel can't open.

If Claude shows no expand button, your organization may not have access. Keep your app working without the side panel.

### Views in a conversation without the side panel

Keep your own full-screen button in the view, and expect this behavior:

* **A `fullscreen` request**: where the side panel isn't available, the view opens full screen when you request `fullscreen` from a click or key press in the view, if Claude offers that mode
* **`fullscreen` without `inline`**: in an organization without the side panel, a view that lists `fullscreen` but not `inline` appears in the conversation

## What happens to an open view when Claude calls a tool

Claude opens a new view for each new tool call. If the new view supports `fullscreen`, it can replace a view that is already open in the side panel or full screen:

* **The open view is full screen**: the new view can replace it, whichever connector the open view came from.
  * The new view must send `ui/notifications/initialized` within 15 seconds of when Claude starts to load it. `app.connect()` sends that notification.
  * The 15 seconds include reading the `ui://` resource and loading the view.
  * A view that starts later appears in the conversation, behind the full-screen view.
* **The open view is in the side panel**: the new view replaces it if both views came from the same connector
* **The new view lists `fullscreen` but not `inline`**: if the side panel shows something else, such as a file or another connector's view, the new view waits behind its card in the conversation

A replaced view that supports `inline` returns to the conversation, and its `displayMode` becomes `inline`. To stop a replaced view from acting on outdated data, see [Supersede older widget instances](/docs/connectors/building/mcp-apps/instance-supersession).

## Troubleshoot display modes

To read what your view logs, such as the mode that a request returned, [open developer tools](/docs/connectors/building/mcp-apps/troubleshooting#open-developer-tools).

### The returned `mode` differs from the mode that you requested

Claude refused the request, and the view didn't move. Check that the request meets requirements such as these:

* **A recent click or key press in the view**: Claude refuses a `fullscreen` request with no recent press, such as a request when the view loads or from a timer
* **Focus in the view**: the view must also have focus. On a button that requests `fullscreen`, don't cancel `mousedown`.
* **A mode that Claude offers**: the requested mode must be in `hostContext.availableDisplayModes`. Check the list before you show your own button.
  * Claude lists `inline` and `fullscreen` there.
  * It lists only `inline` where views can't leave the conversation, such as a chat in its own Claude Desktop window.
* **No open prompt, for a return to the conversation**: while an approval or sign-in prompt is open, Claude refuses an `inline` request from the side panel.

### A view with `preferredDisplayMode` stays in the conversation

The view stays in the conversation in cases such as these:

* **The side panel shows something else**: such as a file, an artifact, or another connector's view
* **The user closed your view**: earlier in the same conversation, they closed the side panel while it showed a view from your connector. Where the panel shows views as tabs, closing the last tab of your connector's views counts too. This case no longer applies after the user opens one of your connector's views with the expand button, or reloads the page.
* **The side panel can't open**: for example, the window is narrow, or the side panel isn't available in the conversation
* **The view doesn't support `fullscreen`**: your [`availableDisplayModes`](#declare-the-display-modes-that-a-view-supports) list doesn't include the mode

### Invalid params error when a view starts or requests a mode

If you list a value that the SDK doesn't define, such as `sidebar`, in `availableDisplayModes`, `ui/initialize` fails with an invalid params error. `app.connect()` then rejects, and the view doesn't start.

If you pass such a value to `requestDisplayMode`, that call also rejects with an invalid params error. The SDK defines the values `inline`, `fullscreen`, and `pip`.

## Next steps

* [Let Claude call tools in your MCP App](/docs/connectors/building/mcp-apps/app-tools): let Claude change what the user has open in the view
* [Let people open your MCP App without asking Claude](/docs/connectors/building/mcp-apps/entry-points): list your app in Claude so that people open it themselves