# Download files from your MCP App
Source: https://claude.com/docs/connectors/building/mcp-apps/download-files

Save a file from your MCP App to the user's device with app.downloadFile. Handle the result, fix rejected requests, and avoid refused file types.

You can save a file, such as a CSV file or an image, from your [MCP App](/docs/connectors/building/mcp-apps/getting-started) to the user's device. For example, in a shopping list app, a user clicks an export button to save the list as a CSV file. Claude asks the user to confirm before the download starts.

Your app's UI runs in Claude in a sandboxed frame, where no download starts from an `<a download>` link, a `blob:` URL, or a `data:` URL. Send each export through [`app.downloadFile`](https://modelcontextprotocol.github.io/ext-apps/api/classes/app.App.html#downloadfile) instead.

This page is for developers whose MCP App already renders in Claude.

> [!NOTE]
>
> These cases are covered on other pages:
>
> * **Building your first MCP App**: see [Add an interactive UI to your MCP server](/docs/connectors/building/mcp-apps/quickstart)
> * **Returning a file to Claude from a tool**: see [Support file uploads and downloads](/docs/connectors/building/files)

## Send a file from a view

A view is one rendered instance of your app's UI in Claude.

To save a file, call `app.downloadFile` with the file's contents in the view's script. The user sees the **Download file** dialog, or **Download files** for several files. The dialog lists the files in your request, and the user clicks **Download** to start the download.

`app.downloadFile` requires `@modelcontextprotocol/ext-apps` 1.1.2 or later.

### Check whether Claude offers downloads

Claude doesn't offer downloads everywhere that your view can appear, so check each time a view starts. After `app.connect()` resolves, read `app.getHostCapabilities()?.downloadFile` in the view's script:

* **If `downloadFile` is set**: show your export control
* **If `downloadFile` isn't set**: offer the content another way, such as text that the user can copy

### Add an export button to a view

Send the download request when the user clicks a control in the view, while the view is on screen, so that the user expects the dialog.

To run this sample, add `<button id="export">` and an element with `id="status"` to the view's HTML. Clicks have no effect while a request is pending, and the user sees no button where Claude doesn't offer downloads:

```ts theme={null}
import { App } from "@modelcontextprotocol/ext-apps";

const app = new App({ name: "Shopping list", version: "1.0.0" });
await app.connect();

const button = document.querySelector("#export");
const status = document.querySelector("#status");

if (app.getHostCapabilities()?.downloadFile) {
  let waiting = false;
  button?.addEventListener("click", async () => {
    if (waiting) {
      return;
    }
    waiting = true;
    let message = "Download started.";
    try {
      const { isError } = await app.downloadFile(
        {
          contents: [
            {
              type: "resource",
              resource: {
                uri: "file:///shopping-list.csv",
                mimeType: "text/csv",
                text: "item,quantity\nmilk,2\n"
              }
            }
          ]
        },
        { timeout: 600_000 }
      );
      if (isError) {
        message = "The download didn't finish.";
      }
    } catch {
      message = "The download couldn't be confirmed.";
    }
    waiting = false;
    if (status) {
      status.textContent = message;
    }
  });
} else {
  button?.remove();
}
```

Open the view in Claude and click the button. The **Download file** dialog appears and lists `shopping-list.csv`.

### Build the `contents` of a download request

Put each file's data and name inside the request's `contents`, and don't include links:

* **File data**: use the `text` field for text and the `blob` field for binary data. Encode `blob` as standard base64 with no `data:` prefix.
* **Links**: omit `resource_link` items, because Claude doesn't fetch them for the view. If you send only `resource_link` items, Claude refuses the request. If you mix them with files, Claude can also refuse the request.
* **File name**: end `uri` with a name and an extension, such as `file:///report.csv`. The last path segment becomes the saved file's name.
* **Characters in the file name**: write a literal space instead of `%20`. Percent-encoding isn't decoded.
  * Characters such as `%`, `:`, `"`, `*`, `<`, `>`, `|`, `~`, and `\` become `_`.
* **Several files**: you can send several files in one request

### Send one download request at a time

Wait for the result of one request before you send the next. If you send a second request from the same view while the **Download file** dialog is open, one of the two requests [ends with `isError: true`](#handle-the-result-of-a-download-request).

## Handle the result of a download request

Read `isError` in the result of `app.downloadFile`:

* **`false`**: Claude started the download
* **`true`**: tell the user that the download didn't finish

You can't tell from the result which of these cases occurred:

* Claude refused the request
* The user canceled
* Claude closed the **Download file** dialog
* Claude couldn't start the download

If no dialog appeared, check the [file types that Claude refuses](#file-types-that-claude-refuses). If the promise rejects and you receive no result, catch the error and [find its cause](#troubleshoot-a-rejected-download-request).

## File types that Claude refuses

If you send a file whose name ends in an extension on Claude's blocked list, Claude refuses the file.

* **Blocked**: the list includes programs, installers, shortcuts, and some script types. Blocked extensions include `.exe`, `.bat`, `.js`, `.jar`, `.dmg`, and `.lnk`.
* **Saved after the user confirms the download**: other script types, such as `.py` and `.sh`

If Claude refuses one file in a request, it refuses the whole request. No dialog appears, and the result has `isError: true`.

## Troubleshoot a rejected download request

For failures outside [the `isError` cases](#handle-the-result-of-a-download-request), the promise from `app.downloadFile` rejects. Read the error's message and `code`.

### `Invalid params for ui/download-file`

The error's message includes this text when you send a malformed request. Causes include a `blob` that isn't [standard base64](#build-the-contents-of-a-download-request) and an item that has no `uri`.

### `Request timed out`

The error's message includes this text when the [MCP Apps SDK](https://modelcontextprotocol.github.io/ext-apps/api/index.html) stops waiting for a result, after 60 seconds by default. Claude sets no time limit on the **Download file** dialog. To wait longer, pass `timeout` in milliseconds in the second argument to `app.downloadFile`, such as `{ timeout: 600_000 }`.

After a timeout, the dialog can remain open with a working **Download** button. Don't tell the user that nothing was saved.

### Code `-32601`, `Method not found`

Claude doesn't offer downloads where this view appears. [Check `app.getHostCapabilities()?.downloadFile`](#check-whether-claude-offers-downloads) before you send the request.

## Next steps

* [Open external links from MCP Apps](/docs/connectors/building/mcp-apps/external-links): take the user to a URL outside Claude
* [Design guidelines](/docs/connectors/building/mcp-apps/design-guidelines#interaction-patterns): decide which interactions belong in the app and which in the conversation
* [Troubleshoot MCP Apps](/docs/connectors/building/mcp-apps/troubleshooting): open developer tools to inspect the view's requests