# Embed a website in an MCP App
Source: https://claude.com/docs/connectors/building/mcp-apps/embedded-sites

Embed your own website in an MCP App. Declare its origin in frameDomains, check whether it loads for your connector, and set your site's frame-ancestors header.

An embedded site is a website that your [MCP App](/docs/connectors/building/mcp-apps/getting-started) loads in an `<iframe>` inside its view. A view is one rendered instance of your app's UI in Claude. For example, you can show your product's own editor or dashboard in a view.

This page is for developers who have a working MCP App in Claude, served by a remote MCP server.

> [!NOTE]
>
> These cases are covered on other pages:
>
> * **Opening a site in a new tab instead**: see [Open external links from MCP Apps](/docs/connectors/building/mcp-apps/external-links)
> * **Building your first MCP App**: see [Add an interactive UI to your MCP server](/docs/connectors/building/mcp-apps/quickstart)

You declare your site's origin, and Claude has to allow that origin for your connector. Before you build, check these points:

* **Where sites load**: Claude applies different rules to directory connectors and custom connectors, so start with [where embedded sites load](#where-embedded-sites-load)
* **Device features**: check [which device features your connector's views lose](#device-features-in-views-that-embed-sites), such as the camera
* **Sign-in**: Claude passes no session to your site, so plan [how users sign in](#sign-a-user-in-to-an-embedded-site)

## Where embedded sites load

Claude has to allow a site's origin for your connector before the site loads.

* **Directory connector**: a connector that has a listing in the [Connectors Directory](/docs/connectors/directory)
* **Custom connector**: a connector that a user adds to Claude by URL

| Your connector | When a site loads |
| - | - |
| Directory connector with a [Verified](/docs/connectors/verification#verified) listing | Only when the listing allows the site's origin |
| Directory connector with a [Community](/docs/connectors/verification#community) listing | Claude blocks the origin |
| Custom connector | Only after the user allows the origin in a conversation. Available to a [limited set of organizations](#availability-of-embedded-sites-for-custom-connectors), and not in every conversation. |
| Local server | Claude blocks the origin. A server on your own machine that Claude reaches through a [tunnel URL](/docs/connectors/building/testing#test-a-local-server) is a custom connector. |

### Allowed origins in a directory connector

For a directory connector, the Verified listing has to allow each origin. If you [declare a new origin](#declare-the-origins-that-a-view-embeds), it can't load until the listing allows it as well. For how a listing becomes Verified, see [Connector verification](/docs/connectors/verification#list-your-own-connector).

When Claude blocks an origin for a directory connector, the view opens and the `<iframe>` doesn't show the site. Claude shows no message, so [show a fallback in the view](#read-the-allowed-origins-in-the-view).

### Allowed origins in a custom connector

Where embedded sites are available for custom connectors, Claude lists the origins that you declare for the view and asks the user to allow them. That request can also warn the user that Anthropic hasn't reviewed the connector or the websites, and the user can still allow them. Under a Verified listing that allows the origins, users get no such warning.

For embedded sites, a connector counts as custom when a user added it by URL and its address matches no directory listing. Check these details of your connector:

* **Characters in the path**: use a lower-case path without `%`, `;`, or `//`. If the path contains a capital letter or one of those characters, the connector doesn't count as custom, and Claude blocks its origins.
* **Query string**: to test a new build of a listed connector, serve the build at its own address. Claude doesn't use the query string when it matches an address to a listing.
* **Server URL that matches a listing**: Claude treats the connector as that directory connector. A site that loaded while you tested is blocked under a [Community](/docs/connectors/verification#community) listing.
* **Connector added many months ago**: the connector may not count as custom. If Claude doesn't ask you to allow the origins, remove the connector and add it again.

### Availability of embedded sites for custom connectors

For custom connectors, embedded sites are available to a limited set of organizations, and not in every conversation. Where they aren't available, expect this behavior:

* Claude blocks the origins, whatever the user allows
* Claude usually doesn't ask the user to allow the origins
* The view opens without the site

Keep a [fallback in the view](#read-the-allowed-origins-in-the-view) for these conversations.

To check your own organization, [test with a custom connector](#test-embedded-sites-with-a-custom-connector). You can't tell from your own organization's result what people in other organizations see.

## Declare the origins that a view embeds

On your server, declare each origin that you put in an `<iframe>` in the view:

1. Add one entry for each origin to [`_meta.ui.csp.frameDomains`](https://modelcontextprotocol.github.io/ext-apps/api/interfaces/app.McpUiResourceCsp.html#framedomains) on the view's `ui://` resource
2. Put `_meta` on the content item that your `resources/read` handler returns. The quickstart's [`resourceDomains` declaration](/docs/connectors/building/mcp-apps/quickstart#add-the-ui-to-the-tool) is in the same place.

This `_meta` object declares one origin:

```json theme={null}
{
  "_meta": {
    "ui": {
      "csp": {
        "frameDomains": ["https://editor.example.com"]
      }
    }
  }
}
```

Put the `_meta.ui` fields `csp`, `domain`, and `permissions` together on the content item. If you set `_meta.ui` on the content item, Claude ignores `_meta.ui` on the `resources/list` entry.

### Accepted forms for a `frameDomains` entry

Write each entry as an `https` origin in one of three forms:

| Form | Example | What the entry matches |
| - | - | - |
| Exact origin | `https://editor.example.com` | That host on the default HTTPS port |
| Origin with a port | `https://editor.example.com:8443` | That host on that port |
| Subdomain wildcard | `https://*.example.com` | Hosts below `example.com`, at any depth |

* You can also add a port to a wildcard entry, such as `https://*.example.com:8443`
* To embed `example.com` itself, add a separate `https://example.com` entry. A wildcard entry doesn't match that host.
* For a custom connector, declare each site with no wildcard
* Omit the path and the trailing slash
* Write an internationalized host name in its `xn--` form

If you write an entry in any other form, Claude treats it as undeclared and still applies the remaining entries.

### Hosts that Claude refuses in `frameDomains`

Claude refuses some hosts in any form. Examples are:

* Anthropic's own domains
* IP addresses
* Private-network names, such as `app.internal`
* Wildcards over a suffix that unrelated parties share, such as `https://*.co.uk`

### Wildcard entries in a directory connector

For a directory connector, compare your wildcard entry with the origins that the listing allows:

* **The listing has the same wildcard or a wider one**: your entry matches all the hosts below the domain
* **The listing is narrower**: your entry matches the listed origins that the wildcard includes

## Read the allowed origins in the view

To see which origins Claude allowed for a view, read [`app.getHostCapabilities()?.sandbox?.csp?.frameDomains`](https://modelcontextprotocol.github.io/ext-apps/api/classes/app.App.html#gethostcapabilities) in the view's script after `app.connect()` resolves.

Choose what the view shows from the list that you read:

* **The list is empty, or it doesn't cover your site's origin**: show a fallback, such as a button that sends [`ui/open-link`](/docs/connectors/building/mcp-apps/external-links)
* **The list is missing**: Claude hasn't reported what it allowed. Load the `<iframe>`, and keep the fallback on screen.
* **The list covers your site's origin**: load the `<iframe>`, and keep the fallback on screen. The site also has to [let Claude frame it](#allow-claude-to-frame-your-site).

Don't treat your declaration as a limit on what a view can embed. The reported list can include origins that the listing allows and that you didn't declare for the view.

Declare every origin that you embed anyway, because Claude can restrict a view to the origins that you declare for it.

## Allow Claude to frame your site

If your site restricts which pages can frame it, allow two origins in its response header: `https://claude.ai` and your connector's sandbox host.

The sandbox host serves the view and is a subdomain of `claudemcpcontent.com`.

1. On your server, set `ui.domain` on the view's `ui://` resource. Without `ui.domain`, the sandbox host differs between conversations. To compute the value, see [Set `ui.domain` for Claude](/docs/connectors/building/mcp-apps/getting-started#set-ui-domain-for-claude).
2. On your site, add both origins to the `frame-ancestors` directive of the `Content-Security-Policy` header

This response header from the site allows both origins. Replace `c3d80a4ed901ee05b21755a88273b4a4.claudemcpcontent.com` with your connector's own sandbox host:

```text theme={null}
Content-Security-Policy: frame-ancestors https://c3d80a4ed901ee05b21755a88273b4a4.claudemcpcontent.com https://claude.ai
```

The site can render in the view once the [`frameDomains` list that Claude reports to the view](#read-the-allowed-origins-in-the-view) covers the site's origin.

Browsers test `frame-ancestors` against every frame above the site, so the site doesn't load if either entry is missing.

> [!WARNING]
>
> List only the exact sandbox host. If you list a wildcard such as `https://*.claudemcpcontent.com`, the MCP Apps of other connectors can frame your site.

## Test embedded sites with a custom connector

To try a site before your connector has a listing, add your server to Claude as a custom connector.

For custom connectors, embedded sites are available to a [limited set of organizations](#availability-of-embedded-sites-for-custom-connectors), and not in every conversation.

1. [Declare the origin](#declare-the-origins-that-a-view-embeds)
2. [Allow Claude to frame your site](#allow-claude-to-frame-your-site). [Compute the sandbox host](/docs/connectors/building/mcp-apps/getting-started#set-ui-domain-for-claude) for the address that you test with, because the host derives from the server URL.
3. [Add your server to Claude as a custom connector](/docs/connectors/building/testing#test-in-claude-as-a-custom-connector)
4. In Claude on the web, start a conversation with the [unified Claude experience](https://support.claude.com/en/articles/16761823-claude-cowork-and-chat-are-one-claude), which combines chat and Cowork. If the message box offers a choice of **Chat** or **Cowork**, your account doesn't have it.
5. Ask Claude to open the view, and name your connector in the message
6. Allow the origins. Claude lists them in one of these places:
   * In the approval request for the tool that opens the view.
   * In a review that you open from a line beside the view. Use the review if no approval request lists them.
7. Confirm that the site renders in the view

After you allow the origins, each one appears in `app.getHostCapabilities()?.sandbox?.csp?.frameDomains`. A view that opened before you allowed them receives an empty list.

On Team and Enterprise plans, an Owner or Primary Owner controls the unified Claude experience with the **Chat and Cowork unified** setting in [**Organization settings > Capabilities**](https://claude.ai/admin-settings/capabilities).

### Check whether your organization has access to embedded sites

To see whether embedded sites are available for custom connectors where the view opened, read the [console line that names `frameDomains`](#console-line-names-framedomains).

After you follow the [test steps](#test-embedded-sites-with-a-custom-connector), your organization may not have access if all of these are true:

* Your connector [counts as custom](#allowed-origins-in-a-custom-connector)
* Claude didn't ask about the origins, in the approval request or beside the view
* The view opens without the site

### Limits on origins in a custom connector

* **All or none**: the view receives every origin that you declare in an accepted form, or none of them
* **Repeated requests**: expect Claude to ask again, for example in a new conversation, or when you declare an origin that the user hasn't seen listed. Keep the list of origins short and stable.
* **Claude's own check of the origins**: if the origins don't pass the check, the view doesn't open, and Claude shows a message in its place. If a single origin is refused, the whole view doesn't open. Delete that origin from `frameDomains`.

## Design your site for the iframe sandbox

An embedded site inherits the sandbox of the view around it, and the browser treats the site as a third-party frame.

* **Pop-ups and new tabs**: `window.open()` and `target="_blank"` links don't open. To open a link:
  1. Post a message from the site to the view.
  2. In the view's script, verify `event.origin` before you send [`ui/open-link`](/docs/connectors/building/mcp-apps/external-links).
* **Dialogs**: `alert()`, `prompt()`, and `print()` have no effect. `confirm()` returns `false`. Build dialogs into the page.
* **Downloads**: a link to a file doesn't download the file
* **Navigation**: the site can navigate its own frame and submit forms to its own origin. The site can't navigate the Claude page.
* **Redirects**: for a redirect in the frame, the destination and each origin that the redirect passes through must be origins that Claude allows

A connector's views load from its own sandbox host under `claudemcpcontent.com`. If you don't set [`ui.domain`](/docs/connectors/building/mcp-apps/getting-started#set-ui-domain-for-claude), each conversation has a different host. If you set it, conversations can share one host, but don't depend on it in every conversation.

### Sessions and cookies in an embedded site

Claude passes no session to the site, and a call to `document.requestStorageAccess()` is rejected. To keep a session inside the frame:

* Set [`ui.domain`](/docs/connectors/building/mcp-apps/getting-started#set-ui-domain-for-claude) on the view's `ui://` resource, so that the site can use `localStorage` in the frame, and cookies in browsers that allow cookies in embedded sites
* Set the session cookie's attributes to `SameSite=None; Secure; Partitioned`
* Don't depend on a session from another tab

To protect a signed-in user's data, do all of these on your site's server:

* Send a [`frame-ancestors` directive](#allow-claude-to-frame-your-site) to restrict which pages can frame your site
* Accept a request that relies on the session cookie to change data or open a WebSocket only if its `Origin` header is your site's own origin
* Refuse a request that relies on the session cookie if its `Sec-Fetch-Site` header is `cross-site`, unless `Sec-Fetch-Mode` is `navigate` or `Origin` is your site's own origin
* Return `Cache-Control: no-store` with each response that contains the user's data, including scripts and style sheets

### Sign a user in to an embedded site

To sign a user in, pass a token from your server to the site through the view:

1. On your server, add a tool that returns a short-lived, single-use token
2. Set the tool's `_meta.ui.visibility` to `["app"]`, which tells clients not to offer the tool to the model
3. In the view's script, call the tool with [`app.callServerTool()`](https://modelcontextprotocol.github.io/ext-apps/api/classes/app.App.html#callservertool)
4. From the view, send the token to the frame with `postMessage`, and set the target origin to the site's exact origin
5. On the site, verify that the message's `event.origin` is `https://` followed by your connector's [sandbox host](#allow-claude-to-frame-your-site)
6. Send the token from the site to your server, which exchanges it for a session only if the request's `Origin` header is your site's own origin

> [!WARNING]
>
> Don't rely on `visibility` to keep the token secret, in any client. A client can still let the model call the tool. The token can then enter the conversation, and anyone who gets it from there can exchange it for a session until it expires.

If your sign-in pages [can be framed](#allow-claude-to-frame-your-site), you can show a sign-in form inside the frame instead, so that no token passes through a tool.

## Device features in views that embed sites

A view can't use the camera, the microphone, location, or clipboard write when Claude allows an origin for it. The sites that the view embeds can't use them either. The view loses these features even if you request them in `_meta.ui.permissions`.

Plan for other views to lose the same features, including views that embed nothing:

* **Directory connector**: when the listing allows an origin, plan for the connector's other views to lose them
* **Custom connector**: plan for every view of the connector to lose them

To see which features Claude granted a view, read `app.getHostCapabilities()?.sandbox?.permissions` in the view's script after `app.connect()` resolves. Each key is a granted feature. Claude on mobile doesn't report these features.

Also plan for `Element.requestFullscreen()` to fail, in views and in embedded sites. Don't depend on a video player's full-screen button.

## Debug an embedded site that fails to load

When a view opens without its site, open the browser's developer console on the Claude page and match the message to its cause. In a Claude app, open the console from the [developer tools](/docs/connectors/building/mcp-apps/troubleshooting#open-developer-tools).

### Content Security Policy error names `frame-src`

Claude didn't allow the origin for this view, and your site receives no request. Check each of these:

* The entry has an [accepted form](#accepted-forms-for-a-framedomains-entry)
* The `_meta` object is [on the content item](#declare-the-origins-that-a-view-embeds)
* Claude [allows origins for your kind of connector](#where-embedded-sites-load)

### Content Security Policy error names `frame-ancestors`

Your site's header doesn't include the sandbox host or `https://claude.ai`, or the view has no fixed sandbox host. Follow the steps in [Allow Claude to frame your site](#allow-claude-to-frame-your-site).

### Console error names `X-Frame-Options`

Your site sends `DENY` or `SAMEORIGIN` in `X-Frame-Options`, and it sends no `frame-ancestors` directive. Send a [`frame-ancestors` directive](#allow-claude-to-frame-your-site) that lists the sandbox host and `https://claude.ai`. When a browser receives both headers, it obeys `frame-ancestors`.

### Console line names `frameDomains`

Look for a console line that begins with `[mcp-ext-apps-host]` and names `frameDomains`. In that line, Claude reports what it did with the origins that you declared. If the console has no such line, don't conclude that Claude allowed the origin.

For a custom connector, use the wording of the line to identify your case:

* `was opened without the sites its resource declares`: embedded sites are available for the connector in that conversation. Either the origins weren't allowed, or they didn't pass Claude's own check.
* `Not among the sites that Claude allows this connector to show`: embedded sites aren't available for custom connectors where the view opened, or the connector [doesn't count as custom](#allowed-origins-in-a-custom-connector)

Ignore errors such as `Unrecognized Content-Security-Policy directive 'webrtc'.`, which come from Claude's own frames.

## Next steps

* [Show your MCP App in the side panel or full screen](/docs/connectors/building/mcp-apps/display-modes): give the embedded site more room than the conversation offers
* [Design guidelines](/docs/connectors/building/mcp-apps/design-guidelines#content-security-policy): declare the other `_meta.ui.csp` fields, for the requests and assets that the view itself loads