# Let people open your MCP App without asking Claude
Source: https://claude.com/docs/connectors/building/mcp-apps/entry-points

Mark a tool as a global entry point so people can open your MCP App from the Artifacts page in Claude, and check why it might not appear.

A global entry point is a mark on one of your connector's tools. After you mark a tool, Claude can list your MCP App on the [**Artifacts**](https://claude.ai/artifacts) page. People open the app from that page without asking Claude for it, and they can pin it to the sidebar.

This page is for developers of a remote connector whose MCP App already renders in Claude. Check which organizations, connectors, and users can use entry points before you build:

* **Organizations**: [check whether your organization has access](#check-whether-your-organization-has-access-to-entry-points)
* **Connectors**: [Verified](/docs/connectors/verification#verified) directory connectors and [custom connectors](/docs/connectors/verification#custom) can have entry points. Connectors installed from a Community listing can't.
* **Users**: a user needs the unified Claude experience, which combines chat and Cowork

Outside these limits, people open your app by asking Claude for it in a conversation.

> [!NOTE]
>
> If your MCP App doesn't render in Claude yet, start with [Get started with MCP Apps](/docs/connectors/building/mcp-apps/getting-started).

## Mark a tool as a global entry point

To mark a tool, change its `_meta` on your server:

1. Add the `openai/ui` key
2. Set the key to an object whose `entrypoints` list contains a `global` entry
3. Keep `ui.resourceUri` in `_meta` as well

This example shows a marked tool as it appears in your server's `tools/list` result:

```json theme={null}
{
  "name": "open_studio",
  "title": "Example Studio",
  "description": "Open Example Studio.",
  "inputSchema": { "type": "object" },
  "_meta": {
    "ui": { "resourceUri": "ui://example/home" },
    "openai/ui": { "entrypoints": [{ "type": "global" }] }
  }
}
```

If you use the MCP Apps SDK, pass the same `_meta` object to [`registerAppTool()`](https://modelcontextprotocol.github.io/ext-apps/api/functions/server-helpers.registerAppTool.html).

You can mark several tools, and Claude can list one app for each marked tool.

### Confirm that Claude lists your app

To test the mark, follow these steps:

1. [Refresh the tools list](#refresh-the-tools-list-after-you-change-an-entry-point) for your connector
2. Open the [**Artifacts**](https://claude.ai/artifacts) page in Claude on the web

A listed app appears as its own tile, or in the page's **New** menu. If you mark many tools on one connector, some of its apps may not get a tile, even if they meet every condition.

If your app isn't listed, check the [conditions for showing an app](#conditions-for-showing-an-app-on-the-artifacts-page).

### Adapt a tool that declares entry points for another host

If your tool already declares the `openai/ui` key for a different host, check that the tool's `_meta` also has `ui.resourceUri`, which Claude needs. The key comes from the OpenAI MCP extensions.

## Design the view that people open from an entry point

A view is one rendered instance of your app's UI in Claude. When a user opens your app from an entry point, the view starts with no request from the user and no existing conversation.

* **Arguments**: make every input optional and show a useful starting state when the arguments are `{}`.
  * Claude can choose a value for an optional input, so don't treat a value as proof of the user's choice.
* **Conversation**: on the web, the app opens in a new conversation each time a user opens it from an entry point
* **Icon**: Claude can show an [icon that you declare](/docs/connectors/building/mcp-apps/design-guidelines#declare-an-app-icon-for-claude) on the app's tile and over the open view
* **Display mode**: on the web, Claude shows the view full screen when the view supports `fullscreen`, so include `fullscreen` if you declare [`availableDisplayModes`](/docs/connectors/building/mcp-apps/design-guidelines#declare-supported-display-modes).
  * Without `fullscreen`, the view appears in the conversation.
* **Approval**: Claude can ask the user for approval before the view opens, so don't count on the view being the first thing that the user sees. Whether it asks can depend on the [tool's permission](/docs/connectors/getting-started#manage-or-disconnect-a-connector), such as **Needs approval**, and on the conversation's permission setting.

### Set the title, name, and description of the marked tool

* **`title`**: set a `title`, because Claude displays it with the connector's name. Use 60 characters or fewer, and leave out Claude's name and Anthropic's name.
* **`name`**: don't put two underscores in a row, two dots in a row, or a dot next to an underscore in the `name`. With any of these, Claude lists the app, but opening it from the entry point can fail.
* **`description`**: write it for conversations too, because Claude can also call the same tool in a conversation where the connector is turned on

## Refresh the tools list after you change an entry point

After you add or edit an entry point, the change can take up to about two hours to appear, even after you reload the page.

To see the change immediately, refresh the tools list:

1. Go to [your connectors](https://claude.ai/customize/connectors/yours) and select your connector
2. Open the three-dot menu and click **Refresh tools list**

You refresh the list for your own account. Other people can still wait for the change.

## Conditions for showing an app on the Artifacts page

Claude shows no error when it doesn't list your app on the [**Artifacts**](https://claude.ai/artifacts) page. If your app isn't listed, [refresh the tools list](#refresh-the-tools-list-after-you-change-an-entry-point) first, then check each condition.

In your server's `tools/list` result, check the `_meta` of the tool that you marked:

* **Entry point**: `_meta["openai/ui"].entrypoints` contains `{ "type": "global" }`
* **View**: `_meta.ui.resourceUri` points to a `ui://` resource
* **Visible to Claude**: `_meta.ui.visibility` is omitted or contains `model`, so that Claude can call the tool

Check the tool's connector:

* **Remote**: the connector is remote, not a local server
* **Verified or custom**: the connector has the Verified label in the directory, or it's a [custom connector](/docs/connectors/verification#custom).
  * If a user installs the connector from a Community listing, Claude doesn't show its apps on the **Artifacts** page or in the sidebar, including pinned apps.
  * For what each label means, see [Connector verification](/docs/connectors/verification#connector-labels).

For each user, including you while you test, check the account and the organization:

* **Unified Claude experience**: the user has [this experience](https://support.claude.com/en/articles/16761823-claude-cowork-and-chat-are-one-claude), which combines chat and Cowork.
  * If the message box offers a choice of **Chat** or **Cowork**, the account doesn't have it.
  * On Team and Enterprise plans, an Owner or Primary Owner controls it with the **Chat and Cowork unified** setting in [**Organization settings > Capabilities**](https://claude.ai/admin-settings/capabilities).
* **Connected**: the user has connected the connector
* **Turned on**: the user hasn't turned off the connector or set the tool to **Blocked**
* **Allowed by the organization**: on Team and Enterprise plans, the organization hasn't set the tool or the connector to **Blocked**
* **Organization access**: the user's organization [has access to entry points](#check-whether-your-organization-has-access-to-entry-points)

Claude can still list an app whose tool is set to **Needs approval**.

### Check whether your organization has access to entry points

To check your own organization, follow these steps:

1. [Refresh the tools list](#refresh-the-tools-list-after-you-change-an-entry-point), then reload Claude on the web
2. If none of your apps is listed and they meet all the other [conditions](#conditions-for-showing-an-app-on-the-artifacts-page), your organization may not have access
3. Keep your app working without an entry point

### Entry points that appear while you test and stay hidden for other people

An app that you see on the **Artifacts** page while you test can still be hidden for other people. For example, suppose you add your server by URL and the same server also has a Community listing:

* **You**: you keep the entry point on the connector that you added by URL
* **People who install the Community listing**: they have no entry point

To move from a Community listing to Verified, see [Connector verification](/docs/connectors/verification#list-your-own-connector).

## Next steps

* [Show your MCP App in the side panel or full screen](/docs/connectors/building/mcp-apps/display-modes): lay out the view for full screen and for the side panel
* [Test your connector](/docs/connectors/building/testing): add your server as a custom connector and open the app yourself
* [Submit a connector](/docs/connectors/building/submission): list your connector and its MCP App in the directory