# Open external links from MCP Apps
Source: https://claude.com/docs/connectors/building/mcp-apps/external-links

Declare allowed link destinations so ui/open-link requests from your directory connector's MCP App open without Claude's confirmation modal.

When your MCP App sends a `ui/open-link` request for a web URL, Claude shows an **Open external link** confirmation modal before navigating. The modal protects users from being silently redirected by an embedded app.

If your connector is published in the [Connectors Directory](/docs/connectors/directory), you can declare a set of trusted destinations that open immediately without the modal. Custom connectors and locally configured servers can't declare them. To skip the modal for a directory connector, [allowlist your destinations](#allowlist-link-destinations) and send each request after a [real user gesture](#user-activation-requirement), then [design your app](#design-for-the-modal) for the cases where the modal still appears.

## Default link behavior

A `ui/open-link` request for a web URL displays a confirmation modal showing the destination URL. If the user confirms, the link opens in a new tab. On the web and in Claude Desktop, if they dismiss the modal, the result has `isError: true`. There, while an approval request is waiting, Claude can also refuse a `ui/open-link` request without showing the modal, with the same result.

## Allowlist link destinations

A directory connector declares the destinations that skip the modal in its directory listing. Provide them in the **Allowed link URIs** field when you [submit](/docs/connectors/building/submission#allowed-link-uris) or update your listing.

Each entry must be an HTTPS origin or a custom URI scheme:

| Entry shape | Example | Matches |
| - | - | - |
| HTTPS origin | `https://docs.example.com` | Any `https://` URL whose hostname is exactly `docs.example.com`, case-insensitive. Subdomains don't match implicitly, so list each one you need. Port isn't compared. |
| Custom URI scheme | `example-app` or `example-app:` | Any URL with the scheme `example-app:`, typically a deep link into your native mobile or desktop app, though Claude Desktop doesn't open these links. |

Entries that don't fit one of these shapes are ignored. This includes bare hostnames such as `example.com`, `http://` origins, and malformed values.

### Allowlist example

Given the following allowlist:

```text theme={null}
https://example.com
https://docs.example.com
example-app
```

These destinations open immediately:

* `https://example.com/pricing`
* `https://docs.example.com/getting-started?ref=claude`
* `example-app://open/project/123`, except in Claude Desktop

These destinations still show the confirmation modal:

* `https://blog.example.com`, because the subdomain isn't listed
* `http://example.com`, because it isn't HTTPS
* `https://example.com.attacker.net`, because the hostname is different

### Restrictions on custom schemes

A custom-scheme entry must name a scheme your application registers and owns. Entries that name a generic, browser-internal, or platform-reserved scheme are rejected. This includes `http`, `https`, `file`, `data`, `javascript`, `blob`, `mailto`, `tel`, `sms`, `intent`, `android-app`, browser-extension schemes, and Windows shell schemes such as `search-ms` and `shell`.

## User-activation requirement

Claude bypasses the modal only when the `ui/open-link` request follows a real user gesture in your app, such as a button click.

If your app sends `ui/open-link` without a preceding gesture, for example programmatically, on a timer, or after the browser's activation window has expired, Claude doesn't bypass the modal, whose confirmation click supplies the gesture the browser requires to open a new tab.

> [!NOTE]
>
> A bypassed `ui/open-link` request resolves successfully once the open is attempted. It doesn't indicate whether the browser actually opened the tab, so don't treat the response as confirmation that the user reached the destination.

## Design for the modal

Even with an allowlist configured, the modal still appears in some cases, so your app should remain usable when it does:

* Custom and local connectors can't declare an allowlist, and your app may run outside the directory during development or in self-hosted deployments
* Web destinations not on your allowlist, or added since your last published directory update, show the modal
* Requests without user activation don't bypass the modal

Provide enough context in your UI that the destination URL shown in the modal is recognizable to the user.

## Next steps

* [Submit a connector](/docs/connectors/building/submission#allowed-link-uris): where the **Allowed link URIs** field fits in your directory submission
* [Design guidelines](/docs/connectors/building/mcp-apps/design-guidelines#interaction-patterns): which interactions belong in your app and which belong in chat
* [Troubleshoot MCP Apps](/docs/connectors/building/mcp-apps/troubleshooting): developer tools for inspecting your app's requests