# Get started with MCP Apps
Source: https://claude.com/docs/connectors/building/mcp-apps/getting-started

See what an MCP App can do in Claude, such as the side panel, app tools, and embedded websites, then try an example and build your own with the SDK.

An MCP App is interactive UI that your MCP server renders inside a Claude conversation, such as an interactive chart or map. You build one with the [MCP Apps SDK](https://modelcontextprotocol.github.io/ext-apps/api/index.html) as part of your own MCP server.

This page is for developers who have an MCP server, or are building one, and want it to show UI in Claude.

> [!NOTE]
>
> These cases are covered on other pages:
>
> * **Deciding whether your MCP server needs UI**: see [Decide what to include in your plugin](/docs/connectors/building/what-to-build)
> * **Building the server first**: see [Build an MCP server for Claude](/docs/connectors/building/index)
> * **Finding and using connectors that have an MCP App**: see [Use interactive connectors in Claude](https://support.claude.com/en/articles/13454812-use-interactive-connectors-in-claude)

Start at the section that matches where you are:

* **Scoping an app, or extending one that already renders in Claude**: see [what an MCP App can do in Claude](#what-an-mcp-app-can-do-in-claude), such as open in the side panel, embed your website, or give Claude tools to call
* **New to MCP Apps**: [try an example in Claude Desktop](#try-an-example-mcp-app-in-claude-desktop) to see how an MCP App looks and behaves
* **Ready to build**: [build your own MCP App](#build-your-own-mcp-app) from a quickstart, an example implementation, or the MCP Apps skills for AI coding agents. First, [check what a capability requires](#check-what-a-capability-requires).

## What an MCP App can do in Claude

* **[Side panel and full screen](/docs/connectors/building/mcp-apps/display-modes)**: show your app beside the conversation or full screen when it needs more room than the conversation gives it
* **[Entry points](/docs/connectors/building/mcp-apps/entry-points)**: let people open your app from the **Artifacts** page in Claude, without asking Claude for the app, and let them pin it to the sidebar
* **[App tools](/docs/connectors/building/mcp-apps/app-tools)**: register tools in your app's UI so that Claude can change what your app shows, such as a list on screen or the selected rows
* **[Messages](/docs/connectors/building/mcp-apps/send-messages)**: send Claude a message from your app, such as when someone clicks a button in your app that asks Claude for a plan
* **[Embedded websites](/docs/connectors/building/mcp-apps/embedded-sites)**: load your own website in an `<iframe>` inside your app, such as your product's editor or dashboard
* **[Downloads](/docs/connectors/building/mcp-apps/download-files)**: save a file from your app to the user's device

### Check what a capability requires

Check requirements such as these before you build:

* **Organization access**: the side panel, entry points, app tools, and embedded websites in custom connectors aren't available in every organization. Before you build on one, check whether your organization has access by following the steps on that capability's page. Test with the [unified Claude experience](https://support.claude.com/en/articles/16761823-claude-cowork-and-chat-are-one-claude), which combines chat and Cowork. Having that experience doesn't mean that your organization has access.
* **Remote server**: app tools, entry points, and embedded websites need a connector that's backed by a [remote server](/docs/connectors/building/index#choose-where-the-server-runs)
* **Verified listing**: for a directory connector, entry points and embedded websites are available only under a [Verified](/docs/connectors/verification#verified) listing.
  * People who install your connector from a [Community](/docs/connectors/verification#community) listing don't get either one, even if both worked while you tested with a custom connector.
  * To compare a directory connector with a custom connector, see [Directory connectors vs custom connectors](/docs/connectors/building/directory-vs-custom).

Claude Desktop runs the [example servers](#try-an-example-mcp-app-in-claude-desktop) as local servers, so test app tools, entry points, and embedded websites with your own server.

[Add your server to Claude as a custom connector](/docs/connectors/building/testing#test-in-claude-as-a-custom-connector), and [expose it through a tunnel](/docs/connectors/building/testing#test-a-local-server) first if it runs on your machine. For the conditions on embedded websites in a custom connector, see [Where embedded sites load](/docs/connectors/building/mcp-apps/embedded-sites#where-embedded-sites-load).

## Try an example MCP App in Claude Desktop

The MCP Apps repository publishes example servers that you run locally with `npx` and connect to Claude Desktop through its configuration file.

### Connect an example server

**1. Install Claude Desktop**

Install Claude Desktop and sign in.

**2. Open the configuration file**

Go to [**Settings > Developer**](https://claude.ai/desktop/settings/desktop/developer) and click **Edit Config**.

**3. Add an example server**

Add one of these example servers to your `claude_desktop_config.json`:

| Example | Description |
| - | - |
| [Customer Segmentation](https://github.com/modelcontextprotocol/ext-apps/tree/main/examples/customer-segmentation-server) | Data visualization with scatter charts and clustering analysis |
| [Map](https://github.com/modelcontextprotocol/ext-apps/tree/main/examples/map-server) | Interactive 3D globe viewer using CesiumJS |
| [ShaderToy](https://github.com/modelcontextprotocol/ext-apps/tree/main/examples/shadertoy-server) | Real-time GLSL shader compilation and display |
| [Sheet Music](https://github.com/modelcontextprotocol/ext-apps/tree/main/examples/sheet-music-server) | ABC notation rendering with interactive audio playback |

The MCP Apps repository has [more examples](https://github.com/modelcontextprotocol/ext-apps/tree/main/examples), each with a ready-to-use config snippet. The config entry for each example in the table runs its server with `npx`, which fetches the latest published version each time. Pin a version, such as `@modelcontextprotocol/server-map@2.0.1`, if you keep an entry beyond trying it out:

```json Customer Segmentation theme={null}
{
  "mcpServers": {
    "customer-segmentation": {
      "command": "npx",
      "args": ["-y", "@modelcontextprotocol/server-customer-segmentation", "--stdio"]
    }
  }
}
```

```json Map theme={null}
{
  "mcpServers": {
    "map": {
      "command": "npx",
      "args": ["-y", "@modelcontextprotocol/server-map", "--stdio"]
    }
  }
}
```

```json ShaderToy theme={null}
{
  "mcpServers": {
    "shadertoy": {
      "command": "npx",
      "args": ["-y", "@modelcontextprotocol/server-shadertoy", "--stdio"]
    }
  }
}
```

```json Sheet Music theme={null}
{
  "mcpServers": {
    "sheet-music": {
      "command": "npx",
      "args": ["-y", "@modelcontextprotocol/server-sheet-music", "--stdio"]
    }
  }
}
```

**4. Save and restart**

Save the file and restart the desktop app to connect the server.

### Ask Claude to use the app

Once the server is connected, prompt Claude to use it. For example, with the customer segmentation server connected, ask Claude to show you recent customer data.

If Claude asks for permission to display the app, click **Allow once**, or **Always allow** for a server you trust. The MCP App renders inline in the conversation.

If the tool runs but no app appears, [Troubleshoot MCP Apps](/docs/connectors/building/mcp-apps/troubleshooting#tool-call-appears-but-the-app-is-invisible) lists what to check.

## Build your own MCP App

* [Add an interactive UI to your MCP server](/docs/connectors/building/mcp-apps/quickstart): add a one-tool MCP App to the quickstart server on this site, in plain JavaScript with no build step
* [MCP Apps Quickstart](https://modelcontextprotocol.github.io/ext-apps/api/documents/Quickstart.html): step-by-step guide to building your first MCP App
* [SDK API documentation](https://modelcontextprotocol.github.io/ext-apps/api/index.html): full API reference
* [Example implementations](https://github.com/modelcontextprotocol/ext-apps/tree/main/examples): vanilla JS, React, Vue, Svelte, and more

To test a server on your machine as a custom connector in Claude, see [Test a local server](/docs/connectors/building/testing#test-a-local-server).

### Register tools and resources once for every host

An MCP App can run in Claude and in other hosts that support MCP Apps from one codebase.

* **On the server**: register your tools and resources with [`registerAppTool()`](https://modelcontextprotocol.github.io/ext-apps/api/functions/server-helpers.registerAppTool.html) and [`registerAppResource()`](https://modelcontextprotocol.github.io/ext-apps/api/functions/server-helpers.registerAppResource.html), which generate each host's metadata for you
* **In the app**: call [`App.connect()`](https://modelcontextprotocol.github.io/ext-apps/api/classes/app.App.html#connect) without a transport argument, and the SDK detects the host and picks the transport

### Set `ui.domain` for Claude

Each host defines its own format for the [`Resource._meta.ui.domain`](https://modelcontextprotocol.github.io/ext-apps/api/interfaces/app.McpUiResourceMeta.html#domain) field, the sandbox origin your app is served from. Put the field on the content item that your `resources/read` handler returns, with the rest of the resource's `_meta.ui`.

For Claude, the value is the first 32 hex characters of the SHA-256 of your server URL, followed by `.claudemcpcontent.com`. Compute it with this command, replacing `https://example.com/mcp` with your server URL:

```shell theme={null}
node -e 'const yourServerUrl = "https://example.com/mcp"; console.log(require("crypto").createHash("sha256").update(yourServerUrl).digest("hex").slice(0,32) + ".claudemcpcontent.com")'
```

For `https://example.com/mcp`, the command prints:

```text theme={null}
c3d80a4ed901ee05b21755a88273b4a4.claudemcpcontent.com
```

If Claude shows an error instead of your app after you set this value, see [Troubleshoot MCP Apps](/docs/connectors/building/mcp-apps/troubleshooting#ui-domain-validation-fails).

### Build with an AI coding agent

If you use an AI coding agent, the [MCP Apps skills](https://github.com/modelcontextprotocol/ext-apps/tree/main/plugins/mcp-apps) guide it through MCP App development. They work in any agent that supports the [Agent Skills](https://agentskills.io) standard, including Claude Code.

In Claude Code, install the MCP Apps skills plugin with these commands:

```text theme={null}
/plugin marketplace add modelcontextprotocol/ext-apps
/plugin install mcp-apps@mcp-apps
```

Once the MCP Apps skills plugin is installed, ask your agent to "Create an MCP App" or "Add a UI to my MCP tool".

### Migrate from the OpenAI Apps SDK

If you have an existing app built on the OpenAI Apps SDK, follow the [migration reference](https://modelcontextprotocol.github.io/ext-apps/api/documents/Migrate_OpenAI_App.html) to move it to the MCP Apps SDK. The MCP Apps skills can also do the migration: ask your agent to "Migrate from OpenAI Apps SDK" or "Convert my OpenAI App to an MCP App".

If your tools already declare global [entry points](/docs/connectors/building/mcp-apps/entry-points) under the `openai/ui` key, check what else each tool needs in Claude in [Mark a tool as a global entry point](/docs/connectors/building/mcp-apps/entry-points#mark-a-tool-as-a-global-entry-point).

After you migrate, [one codebase can run in Claude and in other hosts that support MCP Apps](#register-tools-and-resources-once-for-every-host). One thing that differs is [`ui.domain`](#set-ui-domain-for-claude): each host has its own format.

## Send feedback on MCP Apps

To report a problem or suggest a change to MCP Apps, email [mcp-apps@anthropic.com](mailto:mcp-apps@anthropic.com) or open an issue on the [ext-apps repository](https://github.com/modelcontextprotocol/ext-apps/issues).

## Next steps

* [Design guidelines](/docs/connectors/building/mcp-apps/design-guidelines): display modes, mobile layout, and style variables for an app that feels native to Claude
* [Troubleshoot MCP Apps](/docs/connectors/building/mcp-apps/troubleshooting): developer tools and fixes for an app that doesn't render
* [Submit a connector](/docs/connectors/building/submission): list your server and its MCP App screenshots in the directory
* [Manage your listing after publishing](/docs/connectors/building/after-publishing#update-a-published-connector-or-plugin): update a connector that's already listed in the directory