# Supersede older widget instances
Source: https://claude.com/docs/connectors/building/mcp-apps/instance-supersession

Keep only the newest copy of an MCP App widget active when Claude calls its tool more than once in a conversation, using a server key and BroadcastChannel.

Each time Claude calls a tool that renders an MCP App, Claude mounts a separate iframe in the conversation. No host API unmounts earlier instances when a newer one appears, so by default several live copies of the same widget stay in the conversation. Each copy independently sends [messages](/docs/connectors/building/mcp-apps/send-messages) and [model-context updates](https://modelcontextprotocol.github.io/ext-apps/api/classes/app.App.html#updatemodelcontext), the data a widget makes available for Claude to read through a tool call, not with the user's message.

This page is for MCP App developers whose widget represents a single piece of state, such as a shopping cart or a dashboard, where only the most recent instance should remain interactive. It shows how to use [`BroadcastChannel`](https://developer.mozilla.org/docs/Web/API/BroadcastChannel) so earlier instances disable themselves: [mint an election key on the server](#mint-the-election-key-on-the-server), [run the election in the widget](#run-the-election-in-the-widget), then [handle the production edge cases](#handle-production-edge-cases).

The snippets assume you have registered a UI resource and tool and created an `App` instance from `@modelcontextprotocol/ext-apps`. If you haven't, start with the [SDK Quickstart](https://modelcontextprotocol.github.io/ext-apps/api/documents/Quickstart.html).

## Understand how supersession works

Claude serves all widget iframes from a single connector from the same sandbox origin on `*.claudemcpcontent.com`, and the iframe sandbox includes [`allow-same-origin`](https://developer.mozilla.org/docs/Web/HTML/Element/iframe#sandbox). A `BroadcastChannel` opened in one instance therefore reaches every other instance from the same connector in the current conversation. A fixed `ui.domain` can widen that scope, as [Channel scope and `ui.domain`](#channel-scope-and-ui-domain) explains.

The supersession pattern uses that shared `BroadcastChannel` to elect the newest instance:

1. **The server stamps each tool result with an election key**: it returns a `{createdAt, seq}` pair in [`structuredContent`](https://modelcontextprotocol.io/specification/latest/server/tools#structured-content), the typed JSON payload slot of an MCP tool result. `createdAt` is server wall-clock time and `seq` is a monotonic counter. When Claude calls the tool, the result is stored in the conversation transcript.
2. **A widget announces its key on a shared channel**: shortly after `connect()` resolves, the host delivers the tool result that mounted this widget, through the SDK's [`toolresult` event](https://modelcontextprotocol.github.io/ext-apps/api/types/app.AppEventMap.html). The widget opens a `BroadcastChannel` and, if that event carries its key, broadcasts the key.
3. **A widget that sees a younger sibling marks itself superseded**: it greys out its UI, disables its buttons, and short-circuits all calls that mutate model context or inject messages.

The election covers the copies that are loaded. Claude can unload a copy that's far out of view, so an older copy can become active again when the user scrolls back to it.

## Mint the election key on the server

Use [`registerAppTool`](https://modelcontextprotocol.github.io/ext-apps/api/functions/server-helpers.registerAppTool.html) to register the tool, and return the key in `structuredContent` alongside your normal tool output. A per-process counter works for a demo. A production server should derive the key from something durable, such as a database row ID or a version number on the underlying record. This example registers a `show_cart` tool that returns the key with the cart contents:

```ts theme={null}
import { registerAppTool } from "@modelcontextprotocol/ext-apps/server";
import { z } from "zod";

let callSeq = 0;

registerAppTool(
  server,
  "show_cart",
  {
    title: "Show cart",
    description: "Render the user's shopping cart as an interactive widget.",
    inputSchema: { items: z.array(z.string()).optional() },
    _meta: { ui: { resourceUri: "ui://cart-demo/cart.html" } },
  },
  async ({ items }) => {
    const list = items ?? [];
    const seq = ++callSeq;
    const createdAt = Date.now();
    return {
      content: [{ type: "text", text: `Cart rendered with ${list.length} item(s).` }],
      // The election key travels with the tool result.
      structuredContent: { items: list, seq, createdAt },
    };
  },
);
```

### Understand why the key comes from the server

Client mount time doesn't reflect tool-call order. When a user reopens a stored conversation, Claude lazy-mounts widget cells as they scroll into view, so an older widget can mount after a newer one and would rank as newest in an election based on client timestamps. When Claude calls the tool, the server-minted key is written into the transcript.

## Run the election in the widget

The snippets in this section form a single module. Paste them in order into your widget entry file.

### Read the key from the `toolresult` event

Connect and read the values you need from the host: your instance ID from [`hostContext.toolInfo`](https://modelcontextprotocol.github.io/ext-apps/api/interfaces/app.McpUiHostContext.html#toolinfo), and the server-minted key from the `toolresult` event. The event's `structuredContent` is typed `Record<string, unknown>`, so cast it to the shape your server returns:

```ts theme={null}
import { App } from "@modelcontextprotocol/ext-apps";

type CartResult = { items?: string[]; createdAt?: number; seq?: number };

const app = new App({ name: "cart-demo", version: "1.0.0" });

let superseded = false;
let keyFinalized = false;
let orderKey: number | undefined;
let seq: number | undefined;
let items: string[] = [];

app.addEventListener("toolresult", (params) => {
  const sc = params.structuredContent as CartResult | undefined;
  if (sc?.items) items = sc.items;
  if (sc && Number.isFinite(sc.createdAt)) {
    orderKey = sc.createdAt;
    seq = Number.isFinite(sc.seq) ? sc.seq : undefined;
    keyFinalized = true;
    announce(); // defined in "Broadcast and compare on a shared channel" below
  }
});

await app.connect();
const hostContext = app.getHostContext();
const instanceId = hostContext?.toolInfo?.id ?? crypto.randomUUID();
```

If the event carries no key, this listener doesn't call `announce()`, and the widget stays live when a newer copy appears.

### Broadcast and compare on a shared channel

Broadcast the key and compare against every sibling you hear from. The comparison is `createdAt`, tie-broken by `seq`, then by instance ID for determinism. Ignore inbound messages until your own key is finalized so you never reply with an undefined key:

```ts theme={null}
const channel = new BroadcastChannel("my-app-cart-supersede");
const peers = new Map<string, { orderKey: number; seq?: number; instanceId: string }>();

function isYounger(other: { orderKey: number; seq?: number; instanceId: string }) {
  // keyFinalized guards every call site, so orderKey is set by the time this runs.
  if (other.orderKey !== orderKey) return other.orderKey > orderKey!;
  if (other.seq != null && seq != null && other.seq !== seq) return other.seq > seq;
  return String(other.instanceId) > String(instanceId);
}

function recompute() {
  superseded = [...peers.values()].some(isYounger);
  render(); // defined in "Reflect the state in the UI" below
}

channel.onmessage = (ev) => {
  const msg = ev.data;
  if (!msg || msg.instanceId === instanceId) return;
  if (!keyFinalized) return;
  if (msg.type === "hello") {
    channel.postMessage({ type: "born", instanceId, orderKey, seq });
  }
  peers.set(msg.instanceId, msg);
  recompute();
};

function announce() {
  channel.postMessage({ type: "hello", instanceId, orderKey, seq });
  channel.postMessage({ type: "born", instanceId, orderKey, seq });
}
```

### Gate host-mutating calls on `!superseded`

The election only matters if superseded instances actually stop talking to Claude. Guard every call to [`updateModelContext`](https://modelcontextprotocol.github.io/ext-apps/api/classes/app.App.html#updatemodelcontext) or [`sendMessage`](https://modelcontextprotocol.github.io/ext-apps/api/classes/app.App.html#sendmessage):

```ts theme={null}
// addButton, card, badge: elements in your widget's DOM.
// pickRandomItem: your own helper that returns a string.

function updateModelContext() {
  if (superseded) return;
  app.updateModelContext({
    content: [{ type: "text", text: `Cart has ${items.length} item(s): ${items.join(", ")}.` }],
  });
}

addButton.onclick = () => {
  if (superseded) return;
  items.push(pickRandomItem());
  render();
  updateModelContext();
};
```

### Reflect the state in the UI

In your render function, disable buttons and show a banner that points the user to the newest instance:

```ts theme={null}
function render() {
  card.classList.toggle("superseded", superseded);
  badge.textContent = superseded ? "Superseded" : "Live";
  addButton.disabled = superseded;
}
```

## Handle production edge cases

The election in [Run the election in the widget](#run-the-election-in-the-widget) covers the common case. A production widget also accounts for channel scope under a fixed `ui.domain`, a server key that arrives late, caching the key across remounts, and the requests a custom `postMessage` bridge would drop.

### Channel scope and `ui.domain`

`BroadcastChannel` is same-origin only, and whether you set [`_meta.ui.domain`](https://modelcontextprotocol.github.io/ext-apps/api/interfaces/app.McpUiResourceMeta.html#domain) on your resource decides how far that origin extends:

* **Without `ui.domain`, the default**: Claude derives the iframe origin from the conversation and connector, so the broadcast is scoped to a single conversation
* **With a fixed `ui.domain`**: the origin can be shared across conversations and tabs for your connector. Where it is, a fixed channel name lets a widget in one conversation supersede a widget in another.

Neither `hostContext` nor the tool-call arguments include a Claude-provided conversation ID. If you need both a fixed domain and per-conversation elections, generate your own scope key on the server, such as a UUID minted once per client connection, and return it in `structuredContent` for the widget to append to the channel name.

### Fall back if the server key is delayed

The widget's `toolresult` listener in [Run the election in the widget](#run-the-election-in-the-widget) waits for the event before announcing. If you want the widget to participate in the election even when that event is slow to arrive, replace that listener with one that resolves a promise, and race the promise against a short timeout after `connect()`:

```ts theme={null}
let resolveServerKey!: (k: { orderKey: number; seq?: number }) => void;
const serverKeyReady = new Promise<{ orderKey: number; seq?: number }>(
  (r) => (resolveServerKey = r),
);

// Replaces the toolresult listener from the first widget snippet.
app.addEventListener("toolresult", (params) => {
  const sc = params.structuredContent as CartResult | undefined;
  if (sc?.items) items = sc.items;
  if (sc && Number.isFinite(sc.createdAt)) {
    resolveServerKey({ orderKey: sc.createdAt!, seq: sc.seq });
  }
});

// Place after the announce() definition in the broadcast snippet,
// so channel is initialized before announce() runs.
const serverKey = await Promise.race([
  serverKeyReady,
  new Promise<null>((r) => setTimeout(() => r(null), 1000)),
]);
orderKey = serverKey?.orderKey ?? Date.now();
seq = serverKey?.seq;
keyFinalized = true;
announce();
```

If the server key arrives after the timeout, adopt it, recompute `superseded` against the peers you have already heard from, and re-announce so siblings update their view of you. The recomputed result may flip the instance back to live.

### Don't compare server and client timestamps

If you implemented the delayed-key fallback and fall back to a client-side `Date.now()` while waiting for the server key, tag the key with its source and refuse to compare a client value against a server value. A server `createdAt` from a tool call made hours ago is always smaller than a fresh client timestamp, which would wrongly mark whichever instance happened to fall back as live. Include `keySource` in the broadcast payload, in both `announce()` and the `born` reply, and in the `peers` Map value type so siblings can read it:

```ts theme={null}
type KeySource = "server" | "client";
let keySource: KeySource = "client";

function isYounger(other: { orderKey: number; seq?: number; instanceId: string; keySource: KeySource }) {
  if ((other.keySource === "server") !== (keySource === "server")) return false;
  // keyFinalized guards every call site, so orderKey is set by the time this runs.
  if (other.orderKey !== orderKey) return other.orderKey > orderKey!;
  if (other.seq != null && seq != null && other.seq !== seq) return other.seq > seq;
  return String(other.instanceId) > String(instanceId);
}
```

### Cache the key across remounts

On claude.ai on the web, [`hostContext.toolInfo.id`](https://modelcontextprotocol.github.io/ext-apps/api/interfaces/app.McpUiHostContext.html#toolinfo) can stay the same when a widget loads again, so you can persist the resolved server key to `localStorage` keyed by that ID and reuse it on the next mount until the `toolresult` event arrives. If that event carries a key, use it from then on.

Treat the `localStorage` cache as an optimization rather than a correctness guarantee. On Claude iOS, `toolInfo.id` is `undefined` when a stored conversation is rehydrated, so there is no stable per-instance cache key. Detect that case and skip the cache.

### If you bypass the SDK `App` class

The snippets on this page use the SDK's [`App`](https://modelcontextprotocol.github.io/ext-apps/api/classes/app.App.html) class, which handles the full host request surface and is recommended for production. A minimal `postMessage` bridge you write yourself silently drops requests the host sends to the widget, such as `ping`, a liveness check, and [`ui/resource-teardown`](https://apps.extensions.modelcontextprotocol.io/api/interfaces/app.McpUiResourceTeardownRequest.html), the host's request that the widget clean up before unmount. claude.ai on the web doesn't send either to widgets, and Claude iOS sends `ui/resource-teardown` only when the user navigates away from the conversation, so a bridge that ignores them loses nothing on those hosts.

## Next steps

* [Set `ui.domain` for Claude](/docs/connectors/building/mcp-apps/getting-started#set-ui-domain-for-claude): how to compute `_meta.ui.domain` for Claude
* [Troubleshoot MCP Apps](/docs/connectors/building/mcp-apps/troubleshooting): developer tools and fixes when a widget doesn't render
* [SDK API reference](https://modelcontextprotocol.github.io/ext-apps/api/index.html): `registerAppTool`, `App`, and `McpUiResourceMeta`