# Add an interactive UI to your MCP server
Source: https://claude.com/docs/connectors/building/mcp-apps/quickstart

Add an MCP App to the quickstart MCP server: register a ui:// resource with the MCP Apps SDK, link it to a tool, and check that the server advertises the UI.

An [MCP App](/docs/connectors/building/mcp-apps/getting-started) is interactive UI that your MCP server renders inside a Claude conversation, such as an interactive chart or map. In this quickstart you give the `roll_dice` tool from [Build your first MCP server for Claude](/docs/connectors/building/quickstart) a small UI that draws each die and has a **Roll again** button, by adding about 50 lines to the same `server.mjs` and no build tooling. At the end your server advertises the UI the way an MCP Apps host expects, and you've checked that from the command line.

This quickstart is for developers who finished the first quickstart and have its server on their machine. It stops at what you can verify locally: seeing the UI render needs the server hosted where Claude can reach it, which the last section covers.

> [!NOTE]
>
> * If you haven't built the quickstart server yet, start with [Build your first MCP server for Claude](/docs/connectors/building/quickstart)
> * If you want to see finished MCP Apps running in Claude first, see [Try an example MCP App in Claude Desktop](/docs/connectors/building/mcp-apps/getting-started#try-an-example-mcp-app-in-claude-desktop)
> * If you're adding UI to your own production server, see [Build your own MCP App](/docs/connectors/building/mcp-apps/getting-started#build-your-own-mcp-app) for the SDK documentation and full examples

## Install the MCP Apps SDK

The [MCP Apps SDK](https://github.com/modelcontextprotocol/ext-apps) has two halves: server helpers that attach UI metadata to your tools and resources, and a small browser client that the UI itself loads to talk to the host. One package provides both.

In your terminal, from the `mcp-quickstart` folder, install the `1.x` line of the package, which is the one that pairs with the `1.x` MCP SDK you already have:

```bash theme={null}
npm install @modelcontextprotocol/ext-apps@^1
```

Run `npm ls --depth=0` to confirm. The list now has three packages:

```text theme={null}
mcp-quickstart@1.0.0 /path/to/mcp-quickstart
+-- @modelcontextprotocol/ext-apps@1.7.5
+-- @modelcontextprotocol/sdk@1.30.1
`-- zod@4.6.5
```

This page was verified with `@modelcontextprotocol/ext-apps@1.7.5`.

## Add the UI to the tool

On the server, an MCP App is a resource with a `ui://` URI whose content is the HTML to render, plus a `_meta.ui.resourceUri` field on the tool that points at that resource. When a host that supports MCP Apps calls the tool, it reads that field, fetches the resource, and renders the HTML in a sandboxed frame.

Make these edits to `server.mjs` in order. If you'd rather paste the whole file, it's in [The complete file](#the-complete-file) at the end of this section.

**1. Import the server helpers**

Add one import under the existing SDK imports at the top of `server.mjs`. `registerAppTool` and `registerAppResource` wrap the SDK's own `registerTool` and `registerResource` and fill in the UI metadata for you:

```js server.mjs {4} theme={null}
import { McpServer } from '@modelcontextprotocol/sdk/server/mcp.js';
import { StreamableHTTPServerTransport } from '@modelcontextprotocol/sdk/server/streamableHttp.js';
import { createMcpExpressApp } from '@modelcontextprotocol/sdk/server/express.js';
import { registerAppTool, registerAppResource, RESOURCE_MIME_TYPE } from '@modelcontextprotocol/ext-apps/server';
import { z } from 'zod';
```

**2. Write the UI as an HTML string**

Below the imports and above `function buildServer()`, add the resource URI and the HTML the host will render. The HTML is ordinary markup plus one `<script type="module">`. The highlighted lines are the ones that make it an MCP App: the script loads the SDK's browser client, `App`, from a CDN copy of the version you installed, registers handlers for the tool's input and result, wires the button to call the tool again through the host, and then connects:

```js server.mjs {1,16,18,26-29} theme={null}
const DICE_UI = 'ui://quickstart/dice'; // MCP App resources use the ui:// scheme

const DICE_HTML = `<!DOCTYPE html>
<html><head><meta charset="utf-8"><meta name="color-scheme" content="light dark"><title>Dice</title>
<style>
  body { font: 14px system-ui, sans-serif; margin: 0; padding: 12px; }
  #dice { display: flex; gap: 8px; flex-wrap: wrap; margin: 8px 0; }
  .die { width: 44px; height: 44px; border: 2px solid; border-radius: 10px; display: grid; place-items: center; font-size: 18px; font-weight: 600; }
</style></head>
<body>
<div id="summary">Waiting for a roll…</div>
<div id="dice"></div>
<button id="again" disabled>Roll again</button>
<script type="module">
  // The in-frame client. Loading the prebuilt bundle from a CDN means no bundler in this project.
  import { App } from "https://unpkg.com/@modelcontextprotocol/ext-apps@1.7.5/dist/src/app-with-deps.js";
  const $ = (id) => document.getElementById(id);
  const app = new App({ name: "Dice View", version: "1.0.0" });
  let lastArgs = { sides: 6, count: 1 };
  const show = ({ structuredContent: sc, content }) => {
    $("summary").textContent = sc ? sc.count + "d" + sc.sides + " → total " + sc.total : (content?.[0]?.text ?? "?");
    $("dice").replaceChildren(...(sc?.rolls ?? []).map((n) => Object.assign(document.createElement("div"), { className: "die", textContent: n })));
    $("again").disabled = false;
  };
  // Set handlers before connect() so the first tool-input and tool-result notifications aren't missed.
  app.ontoolinput = ({ arguments: args }) => { if (args) lastArgs = { ...lastArgs, ...args }; };
  app.ontoolresult = show;                     // the host pushes the tool result here; draw it
  $("again").onclick = async () => show(await app.callServerTool({ name: "roll_dice", arguments: lastArgs }));
  await app.connect();                         // handshake with the host
</script>
</body></html>`;
```

If you change the installed `ext-apps` version, change the version in the `unpkg.com` URL to match.

**3. Link the tool to the UI**

Inside `buildServer()`, replace the `server.registerTool(` call with `registerAppTool(server,` and make two additions, both highlighted: a `_meta.ui.resourceUri` entry that names the UI resource, and a `structuredContent` object in the result. The UI reads `structuredContent` to draw the dice, and the `content` text stays for hosts that don't render UI:

```js server.mjs {1-2,11,17-18} theme={null}
  registerAppTool(
    server,
    'roll_dice',
    {
      title: 'Roll dice',
      description: 'Roll `count` dice with `sides` sides each. Returns each roll and the total.',
      inputSchema: {
        sides: z.number().int().min(2).max(100).describe('Number of sides per die (2-100)'),
        count: z.number().int().min(1).max(10).default(1).describe('How many dice to roll (1-10)'),
      },
      _meta: { ui: { resourceUri: DICE_UI } }, // tells the host which resource renders this tool
    },
    async ({ sides, count }) => {
      const rolls = Array.from({ length: count }, () => 1 + Math.floor(Math.random() * sides));
      const total = rolls.reduce((a, b) => a + b, 0);
      return {
        content: [{ type: 'text', text: `Rolled ${count}d${sides}: [${rolls.join(', ')}] total=${total}` }], // text-only hosts read this
        structuredContent: { sides, count, rolls, total }, // the UI reads this
      };
    },
  );
```

**4. Register the UI resource**

Still inside `buildServer()`, before `return server;`, register the resource that serves the HTML. `registerAppResource` sets the MIME type an MCP App resource must have, `text/html;profile=mcp-app`, which the SDK exports as `RESOURCE_MIME_TYPE`. The highlighted `csp` line tells the host's sandbox to allow scripts from `unpkg.com`, because by default the frame only runs scripts that are inline or from its own origin, and the `App` import would be blocked. For production, serve the client script from your own origin, or bundle it into the HTML, and list only that origin in `resourceDomains`:

```js server.mjs {4,6} theme={null}
  registerAppResource(server, 'Dice view', DICE_UI, { description: 'Interactive view for roll_dice' }, async () => ({
    contents: [{
      uri: DICE_UI,
      mimeType: RESOURCE_MIME_TYPE,
      text: DICE_HTML,
      _meta: { ui: { csp: { resourceDomains: ['https://unpkg.com'] } } }, // let the sandbox load the App script
    }],
  }));
  return server;
```

Run `node --check server.mjs` to catch typos. It prints nothing when the file parses.

### The complete file

For reference, this is `server.mjs` with every edit applied. Everything below `buildServer()` is unchanged from the first quickstart.

> [accordion] server.mjs with the MCP App added
>
> ```js server.mjs theme={null}
> import { McpServer } from '@modelcontextprotocol/sdk/server/mcp.js';
> import { StreamableHTTPServerTransport } from '@modelcontextprotocol/sdk/server/streamableHttp.js';
> import { createMcpExpressApp } from '@modelcontextprotocol/sdk/server/express.js';
> import { registerAppTool, registerAppResource, RESOURCE_MIME_TYPE } from '@modelcontextprotocol/ext-apps/server';
> import { z } from 'zod';
>
> const DICE_UI = 'ui://quickstart/dice'; // MCP App resources use the ui:// scheme
>
> const DICE_HTML = `<!DOCTYPE html>
> <html><head><meta charset="utf-8"><meta name="color-scheme" content="light dark"><title>Dice</title>
> <style>
>   body { font: 14px system-ui, sans-serif; margin: 0; padding: 12px; }
>   #dice { display: flex; gap: 8px; flex-wrap: wrap; margin: 8px 0; }
>   .die { width: 44px; height: 44px; border: 2px solid; border-radius: 10px; display: grid; place-items: center; font-size: 18px; font-weight: 600; }
> </style></head>
> <body>
> <div id="summary">Waiting for a roll…</div>
> <div id="dice"></div>
> <button id="again" disabled>Roll again</button>
> <script type="module">
>   // The in-frame client. Loading the prebuilt bundle from a CDN means no bundler in this project.
>   import { App } from "https://unpkg.com/@modelcontextprotocol/ext-apps@1.7.5/dist/src/app-with-deps.js";
>   const $ = (id) => document.getElementById(id);
>   const app = new App({ name: "Dice View", version: "1.0.0" });
>   let lastArgs = { sides: 6, count: 1 };
>   const show = ({ structuredContent: sc, content }) => {
>     $("summary").textContent = sc ? sc.count + "d" + sc.sides + " → total " + sc.total : (content?.[0]?.text ?? "?");
>     $("dice").replaceChildren(...(sc?.rolls ?? []).map((n) => Object.assign(document.createElement("div"), { className: "die", textContent: n })));
>     $("again").disabled = false;
>   };
>   // Set handlers before connect() so the first tool-input and tool-result notifications aren't missed.
>   app.ontoolinput = ({ arguments: args }) => { if (args) lastArgs = { ...lastArgs, ...args }; };
>   app.ontoolresult = show;                     // the host pushes the tool result here; draw it
>   $("again").onclick = async () => show(await app.callServerTool({ name: "roll_dice", arguments: lastArgs }));
>   await app.connect();                         // handshake with the host
> </script>
> </body></html>`;
>
> function buildServer() {
>   const server = new McpServer({ name: 'quickstart-server', version: '1.0.0' }); // the name Claude sees
>
>   registerAppTool(
>     server,
>     'roll_dice',
>     {
>       title: 'Roll dice',
>       description: 'Roll `count` dice with `sides` sides each. Returns each roll and the total.',
>       inputSchema: {
>         sides: z.number().int().min(2).max(100).describe('Number of sides per die (2-100)'),
>         count: z.number().int().min(1).max(10).default(1).describe('How many dice to roll (1-10)'),
>       },
>       _meta: { ui: { resourceUri: DICE_UI } }, // tells the host which resource renders this tool
>     },
>     async ({ sides, count }) => {
>       const rolls = Array.from({ length: count }, () => 1 + Math.floor(Math.random() * sides));
>       const total = rolls.reduce((a, b) => a + b, 0);
>       return {
>         content: [{ type: 'text', text: `Rolled ${count}d${sides}: [${rolls.join(', ')}] total=${total}` }], // text-only hosts read this
>         structuredContent: { sides, count, rolls, total }, // the UI reads this
>       };
>     },
>   );
>
>   registerAppResource(server, 'Dice view', DICE_UI, { description: 'Interactive view for roll_dice' }, async () => ({
>     contents: [{
>       uri: DICE_UI,
>       mimeType: RESOURCE_MIME_TYPE,
>       text: DICE_HTML,
>       _meta: { ui: { csp: { resourceDomains: ['https://unpkg.com'] } } }, // let the sandbox load the App script
>     }],
>   }));
>   return server;
> }
>
> // Streamable HTTP: every MCP message arrives as a POST to /mcp. Stateless, so each request gets a fresh server.
> const app = createMcpExpressApp(); // Express app with JSON parsing and localhost protection built in
> app.post('/mcp', async (req, res) => {
>   const server = buildServer();
>   const transport = new StreamableHTTPServerTransport({ sessionIdGenerator: undefined }); // undefined = no sessions
>   res.on('close', () => { transport.close(); server.close(); });
>   await server.connect(transport);
>   await transport.handleRequest(req, res, req.body);
> });
> const notAllowed = (req, res) => res.status(405).json({ jsonrpc: '2.0', error: { code: -32000, message: 'Method not allowed.' }, id: null });
> app.get('/mcp', notAllowed);
> app.delete('/mcp', notAllowed);
>
> const PORT = Number(process.env.PORT ?? 3000);
> app.listen(PORT, '127.0.0.1', (err) => { // Express 5 reports a taken port here instead of throwing
>   if (err) { console.error(`failed to listen on ${PORT}: ${err.message}`); process.exit(1); }
>   console.log(`quickstart-server listening on http://localhost:${PORT}/mcp`);
> });
> ```

## Check that the server advertises the UI

A host discovers the UI from the `_meta` on the tool in `tools/list` and loads it from `resources/read`, and your server now returns both. You can see both with `curl` before any host is involved.

**1. Restart the server**

In the terminal where the server runs, press `Ctrl+C` to stop it, then start it again from the `mcp-quickstart` folder so it picks up your edits:

```bash theme={null}
node server.mjs
```

It prints `quickstart-server listening on http://localhost:3000/mcp` as before.

**2. Check the tool points at the UI**

In your second terminal, list the tools again:

```bash theme={null}
curl -sS -X POST http://localhost:3000/mcp \
  -H 'Content-Type: application/json' \
  -H 'Accept: application/json, text/event-stream' \
  -d '{"jsonrpc":"2.0","id":2,"method":"tools/list","params":{}}'
```

The `roll_dice` entry now ends with a `_meta` object naming the resource. The helper also writes the same URI under the legacy flat key `ui/resourceUri`. The rest of the entry is shortened to `...` here:

```text theme={null}
data: {"result":{"tools":[{"name":"roll_dice", ... ,"_meta":{"ui":{"resourceUri":"ui://quickstart/dice"},"ui/resourceUri":"ui://quickstart/dice"}}]},"jsonrpc":"2.0","id":2}
```

**3. Read the UI resource**

Fetch the resource the way a host does, by its `ui://` URI:

```bash theme={null}
curl -sS -X POST http://localhost:3000/mcp \
  -H 'Content-Type: application/json' \
  -H 'Accept: application/json, text/event-stream' \
  -d '{"jsonrpc":"2.0","id":4,"method":"resources/read","params":{"uri":"ui://quickstart/dice"}}'
```

The reply carries the MCP App MIME type and your HTML as `text`, shortened here after the opening tags:

```text theme={null}
data: {"result":{"contents":[{"uri":"ui://quickstart/dice","mimeType":"text/html;profile=mcp-app","text":"<!DOCTYPE html>\n<html><head><meta charset=\"utf-8\"> ...
```

**4. Call the tool and see the structured result**

Call `roll_dice` once more:

```bash theme={null}
curl -sS -X POST http://localhost:3000/mcp \
  -H 'Content-Type: application/json' \
  -H 'Accept: application/json, text/event-stream' \
  -d '{"jsonrpc":"2.0","id":5,"method":"tools/call","params":{"name":"roll_dice","arguments":{"sides":6,"count":4}}}'
```

The result has both the text block and the `structuredContent` object the UI draws from:

```text theme={null}
data: {"result":{"content":[{"type":"text","text":"Rolled 4d6: [1, 3, 1, 2] total=7"}],"structuredContent":{"sides":6,"count":4,"rolls":[1,3,1,2],"total":7}},"jsonrpc":"2.0","id":5}
```

Claude Code still works with the server after these edits, as a text-only client: `claude mcp list` shows `quickstart` connected, and the same `claude -p` prompt from the first quickstart calls the tool and reports the rolls. One difference shows up in the `stream-json` output: because the tool now returns `structuredContent`, the `tool_result` Claude receives is that JSON object as a string, such as `{"sides":20,"count":3,"rolls":[7,11,12],"total":30}`, rather than your `content` text.

## See the UI render in Claude

Rendering the UI takes a host that supports MCP Apps, such as the Claude desktop app. Claude Code calls the tool as text and doesn't render the UI. When you add a server by its URL on claude.ai or in the desktop app, Claude connects to it from Anthropic's infrastructure over the internet, so a `localhost` address isn't reachable that way. To see an MCP App render, take one of these routes:

* **Host this server and add it as a custom connector**: give the server a public HTTPS URL, or expose it through a tunnel while you iterate as [Test a local server](/docs/connectors/building/testing#test-a-local-server) describes. Then [add it by URL](/docs/connectors/custom/add-unlisted#add-a-connector-by-url), turn the connector on in a chat, and ask Claude to roll dice. If the tool runs but no UI appears, [Troubleshoot MCP Apps](/docs/connectors/building/mcp-apps/troubleshooting) lists what to check
* **Run a finished example locally in Claude Desktop**: [Try an example MCP App in Claude Desktop](/docs/connectors/building/mcp-apps/getting-started#try-an-example-mcp-app-in-claude-desktop) connects one of the SDK's example servers through the desktop app's configuration file, with nothing to host

Before you host this server for other people, add authentication, because as written it lets anyone who can reach it call its tools. [Authentication for connectors](/docs/connectors/building/authentication) covers the options.

## Next steps

* [What an MCP App can do in Claude](/docs/connectors/building/mcp-apps/getting-started#what-an-mcp-app-can-do-in-claude): show the UI in the side panel or full screen, let Claude call tools in it, and more
* [Design guidelines](/docs/connectors/building/mcp-apps/design-guidelines): choose a display mode and use Claude's style variables so the UI looks native in the conversation
* [Set `ui.domain` for Claude](/docs/connectors/building/mcp-apps/getting-started#set-ui-domain-for-claude): let conversations share one sandbox origin, which the UI needs if it runs its own OAuth flow
* [Troubleshoot MCP Apps](/docs/connectors/building/mcp-apps/troubleshooting): open developer tools in Claude and fix a UI that doesn't appear
* [Submit a connector](/docs/connectors/building/submission): list the server in the directory, including the screenshots an MCP App listing needs