# Send messages to Claude from your MCP App
Source: https://claude.com/docs/connectors/building/mcp-apps/send-messages

Send a message from your MCP App's view to Claude with app.sendMessage. Handle each result, and keep messages within what Claude accepts.

You can send Claude a message from your [MCP App](/docs/connectors/building/mcp-apps/getting-started) when a user acts in the app and needs Claude to do something. For example, in a shopping list app, a user clicks a button to ask Claude to plan dinners from the list.

Claude acts on a message only with the user's agreement. Unless the user has already agreed to your app's messages, they agree by allowing the message or by sending it themselves from their message box.

> [!NOTE]
>
> This page is for developers whose MCP App already renders in Claude. If you don't have an MCP App yet, start with [Add an interactive UI to your MCP server](/docs/connectors/building/mcp-apps/quickstart).

## Send a message from a view

A view is one rendered instance of your app's UI in Claude.

To send Claude a message, call [`app.sendMessage`](https://modelcontextprotocol.github.io/ext-apps/api/classes/app.App.html#sendmessage) in the view's script. Claude receives the call as a `ui/message` request. Pass these fields:

* **`role`**: set it to `"user"`
* **`content`**: put the message here as `text` blocks

Send the message when the user clicks or presses a key in the view, not when the view loads, so that the user expects what follows.

This sample is the script for a view that shows a shopping list. It sends a message when the user clicks a button. To run the sample, add `<button id="plan">` and an element with `id="status"` to the view's HTML.

```ts theme={null}
import { App } from "@modelcontextprotocol/ext-apps";

const app = new App({ name: "Shopping list", version: "1.0.0" });
await app.connect();

const button = document.querySelector("#plan");
const status = document.querySelector("#status");

button?.addEventListener("click", async () => {
  let message = "Continue in the conversation.";
  try {
    const { isError } = await app.sendMessage({
      role: "user",
      content: [
        { type: "text", text: "Plan three dinners from this shopping list: milk, eggs, rice, and spinach." }
      ]
    });
    if (isError) {
      message = "Claude didn't take the request.";
    }
  } catch {
    message = "The request couldn't be confirmed.";
  }
  if (status) {
    status.textContent = message;
  }
});
```

To test the sample, click the button in Claude. Unless you've already agreed to this app's messages, Claude does one of these once it accepts the message:

* Asks you to allow the message
* Places the text in your message box, ready to send

## Write a message that the user can agree to

Write the message as a request that the user can read and agree to. Put everything that Claude needs in the message itself.

* **Caution**: when Claude fills the message box with your view's text, a caution can appear above the box. The caution opens with "Use caution before running this prompt."
* **Existing draft**: Claude doesn't replace a draft that the user already has in the message box unless they agree

## Handle the result of `app.sendMessage`

In the view's script, handle an error result, a result with no error, and a rejected promise, as the sample does:

* **`isError: true`**: treat the message as not accepted
* **A result with no error**: you can receive this result before the user agrees, and you can't learn their decision from it. Don't treat it as evidence that Claude read the message.
* **A rejected promise**: when the [MCP Apps SDK](https://modelcontextprotocol.github.io/ext-apps/api/index.html) stops waiting, after 60 seconds by default, the promise rejects. Don't tell the user that the message wasn't sent, because Claude can still have it after that time.

If you send a malformed request, the promise rejects or the result has `isError: true`.

Keep the control that sends the message usable, so that the user can try again.

## Messages that Claude accepts

If you break a length or character rule, Claude can refuse the message.

* **Content**: send `text` blocks that aren't blank. Claude refuses a blank message, and can refuse a message that contains any other kind of block.
* **Length**: send at most 8,000 characters, counted across all blocks, plus one for each block after the first
* **Invisible characters**: leave out invisible characters, such as soft hyphens and zero-width spaces, unless Claude recognizes them as part of an emoji or a writing system. Persian, Hindi, and Thai are examples of such writing systems.
* **Line breaks**: use at most three consecutive line breaks
* **Spaces and tabs**: use at most 64 consecutive spaces or tabs
* **Pace**: send a message when the user acts, not on a timer, and don't retry in code.
  * If you send messages quickly one after another, Claude can refuse them.
  * After the user declines a message, Claude can refuse later messages for a short time.

## Next steps

* [Let Claude call tools in your MCP App](/docs/connectors/building/mcp-apps/app-tools): let Claude change what the user has open in the view
* [Supersede older widget instances](/docs/connectors/building/mcp-apps/instance-supersession): stop an older copy of your app from sending messages
* [Design guidelines](/docs/connectors/building/mcp-apps/design-guidelines#interaction-patterns): decide which interactions belong in the app and which in the conversation
* [Troubleshoot MCP Apps](/docs/connectors/building/mcp-apps/troubleshooting): open developer tools to inspect the view's requests