# Blend your MCP App with Claude's theme
Source: https://claude.com/docs/connectors/building/mcp-apps/transparent-theming

Make your MCP App's background transparent and style it with Claude's host style variables so it blends into the conversation in light and dark mode.

Claude renders MCP Apps inside a sandboxed iframe, and every frame between your widget and the chat surface already has a transparent background so the conversation can show through. If you leave your own background transparent and style text and borders with the host's [style variables](/docs/connectors/building/mcp-apps/design-guidelines#style-variables), your app looks like part of the conversation rather than an embedded box. It also follows the user's light or dark mode automatically.

This page is for developers who already have an MCP App rendering in Claude and want it to match the host theme. The snippets assume you have registered a UI resource and created an `App` instance from `@modelcontextprotocol/ext-apps`. If you haven't, start with the [SDK Quickstart](https://modelcontextprotocol.github.io/ext-apps/api/documents/Quickstart.html). To match the host theme, [let the host background show through](#let-the-host-background-show-through), then [apply the host style variables](#apply-the-host-style-variables) at runtime.

## Let the host background show through

Every frame Claude places between your widget and the chat surface is already transparent, so transparency holds as long as your own document doesn't paint over it. Leave the body background unpainted, declare `color-scheme`, and request a borderless frame.

### Don't paint a body background

Any opaque background on `<html>` or `<body>` hides the chat surface behind it. Explicitly set both to `transparent`:

```css theme={null}
html,
body {
  margin: 0;
  background: transparent;
}
```

### Declare `color-scheme` in your document head

Browsers give iframe documents an opaque canvas backdrop, white in light mode and near-black in dark mode, when the iframe's [`color-scheme`](https://developer.mozilla.org/docs/Web/CSS/color-scheme) differs from the embedding page. Declaring both schemes opts your document into whichever mode the host is in, so the browser drops the backdrop and makes the CSS [`light-dark()`](https://developer.mozilla.org/docs/Web/CSS/color_value/light-dark) values in Claude's tokens resolve correctly:

```html theme={null}
<meta name="color-scheme" content="light dark" />
```

### Request a borderless frame

Set [`prefersBorder: false`](https://modelcontextprotocol.github.io/ext-apps/api/interfaces/app.McpUiResourceMeta.html#prefersborder) in your UI resource's [`_meta.ui`](https://modelcontextprotocol.github.io/ext-apps/api/interfaces/app.McpUiResourceMeta.html) object so the host doesn't wrap your widget in its own bordered card. Claude web's default is already borderless, but other hosts differ, so being explicit keeps your app portable. Register the resource with [`registerAppResource`](https://modelcontextprotocol.github.io/ext-apps/api/functions/server-helpers.registerAppResource.html):

```ts theme={null}
import {
  registerAppResource,
  RESOURCE_MIME_TYPE,
} from "@modelcontextprotocol/ext-apps/server";

registerAppResource(server, "My Widget", "ui://my-app/widget.html", {}, async () => ({
  contents: [
    {
      uri: "ui://my-app/widget.html",
      mimeType: RESOURCE_MIME_TYPE,
      text: widgetHtml, // the bundled HTML string of your widget; see the SDK Quickstart
      _meta: {
        ui: {
          prefersBorder: false,
          // lets applyHostFonts load Anthropic Sans; see "Allow the host font origin in your CSP"
          csp: { resourceDomains: ["https://assets.claude.ai"] },
        },
      },
    },
  ],
}));
```

## Apply the host style variables

Claude passes a [`hostContext`](https://modelcontextprotocol.github.io/ext-apps/api/interfaces/app.McpUiHostContext.html) object to your widget during the [`connect()`](https://modelcontextprotocol.github.io/ext-apps/api/classes/app.App.html#connect) handshake. The fields relevant to theming are:

| Field | Contents |
| :- | :- |
| `theme` | `"light"` or `"dark"` |
| `styles.variables` | CSS custom properties: `--color-background-*`, `--color-text-*`, `--color-border-*`, `--color-ring-*`, `--font-*`, `--border-radius-*`, `--border-width-*` |
| `styles.css.fonts` | `@font-face` rules for Anthropic Sans, served from `https://assets.claude.ai` |

The [Style variables](/docs/connectors/building/mcp-apps/design-guidelines#style-variables) section of the design guidelines lists every variable and its light- and dark-mode value.

### Read `hostContext` and listen for changes

The [`App`](https://modelcontextprotocol.github.io/ext-apps/api/classes/app.App.html) class exposes the initial context via [`getHostContext()`](https://modelcontextprotocol.github.io/ext-apps/api/classes/app.App.html#gethostcontext) once `connect()` resolves, and delivers subsequent updates, such as the user toggling dark mode, through the [`hostcontextchanged`](https://modelcontextprotocol.github.io/ext-apps/api/types/app.AppEventMap.html) event. Register the listener before you connect so you don't miss an early update.

The SDK provides helpers that do the DOM work for you, and React hooks that wrap them:

* [`applyDocumentTheme(theme)`](https://modelcontextprotocol.github.io/ext-apps/api/functions/app.applyDocumentTheme.html) sets `<html data-theme>` and the root `color-scheme`, so `[data-theme="dark"]` selectors and `light-dark()` values resolve correctly
* [`applyHostStyleVariables(variables)`](https://modelcontextprotocol.github.io/ext-apps/api/functions/app.applyHostStyleVariables.html) writes every entry in `styles.variables` onto `:root` as a CSS custom property
* [`applyHostFonts(fontCss)`](https://modelcontextprotocol.github.io/ext-apps/api/functions/app.applyHostFonts.html) injects the host's `@font-face` rules once
* [`useApp(options)`](https://modelcontextprotocol.github.io/ext-apps/api/functions/_modelcontextprotocol_ext-apps_react.useApp.html) creates and connects the `App` instance for you in React
* [`useHostStyles(app, hostContext)`](https://modelcontextprotocol.github.io/ext-apps/api/functions/_modelcontextprotocol_ext-apps_react.useHostStyles.html) applies the theme, variables, and fonts and re-applies on `hostcontextchanged`

Keep the `<meta name="color-scheme">` tag in your document head even though `applyDocumentTheme` also sets `color-scheme` at runtime. The tag covers the first paint before your script runs and prevents an opaque-backdrop flash.

This example applies the theme, variables, and fonts on connect and again on every host context change:

```ts TypeScript theme={null}
import {
  App,
  applyDocumentTheme,
  applyHostFonts,
  applyHostStyleVariables,
  type McpUiHostContext,
} from "@modelcontextprotocol/ext-apps";

function applyHostContext(ctx: Partial<McpUiHostContext>) {
  if (ctx.theme) applyDocumentTheme(ctx.theme);
  if (ctx.styles?.variables) applyHostStyleVariables(ctx.styles.variables);
  if (ctx.styles?.css?.fonts) applyHostFonts(ctx.styles.css.fonts);
}

const app = new App({ name: "my-app", version: "1.0.0" });

// Updates carry only the fields that changed.
app.addEventListener("hostcontextchanged", (changed) => applyHostContext(changed));

await app.connect();
const initial = app.getHostContext();
if (initial) applyHostContext(initial);
```

```tsx React theme={null}
import { useApp, useHostStyles } from "@modelcontextprotocol/ext-apps/react";

function Widget() {
  const { app } = useApp({
    appInfo: { name: "my-app", version: "1.0.0" },
    capabilities: {},
  });
  // Applies theme + CSS variables + fonts, and re-applies on host-context-changed.
  useHostStyles(app, app?.getHostContext());
  return <div className="card">…</div>;
}
```

### Reference the variables in your CSS

Once the variables are on `:root`, reference them directly. Provide fallbacks so the widget is still readable when rendered outside a host:

```css theme={null}
body {
  font-family: var(--font-sans, system-ui, sans-serif);
  color: var(--color-text-primary, light-dark(#141413, #faf9f5));
}
.card {
  border: var(--border-width-regular, 0.5px) solid var(--color-border-primary);
  border-radius: var(--border-radius-md, 8px);
}
```

> [!NOTE]
>
> Claude's token values use CSS `light-dark()`, so once `applyDocumentTheme` has set the root `color-scheme`, every `--color-*` variable resolves to the right variant without any `[data-theme]` selectors on your side.

### Allow the host font origin in your CSP

For `applyHostFonts` to load the `@font-face` files, your resource's [`_meta.ui.csp`](https://modelcontextprotocol.github.io/ext-apps/api/interfaces/app.McpUiResourceMeta.html#csp) allowlist must include `https://assets.claude.ai` in [`resourceDomains`](https://modelcontextprotocol.github.io/ext-apps/api/interfaces/app.McpUiResourceCsp.html#resourcedomains), as the [`registerAppResource` snippet](#request-a-borderless-frame) shows. `resourceDomains` also adds the listed origins to `script-src` and `style-src`, so keep it to origins you trust to serve executable code. Prefer bundling third-party fonts into your widget rather than allowlisting public CDNs.

## Next steps

* [Style variables](/docs/connectors/building/mcp-apps/design-guidelines#style-variables): the full variable palette in the design guidelines
* [Visual design](/docs/connectors/building/mcp-apps/design-guidelines#visual-design): usage guidance for color, typography, and spacing in the design guidelines
* [Supersede older widget instances](/docs/connectors/building/mcp-apps/instance-supersession): keep only the newest copy of your widget active in a conversation
* [SDK API reference](https://modelcontextprotocol.github.io/ext-apps/api/index.html): `App`, `McpUiHostContext`, and `McpUiResourceMeta`