# Troubleshoot MCP Apps
Source: https://claude.com/docs/connectors/building/mcp-apps/troubleshooting

Debug MCP Apps in Claude with developer tools on desktop and iOS, and fix invisible apps, large tool results, iOS-only request failures, and ui.domain errors.

When an MCP App doesn't render or load correctly in Claude, the tool call usually still appears in the conversation. This page is for developers debugging their own MCP App. [Open the developer tools](#open-developer-tools) in Claude Desktop or on iOS to inspect the app's iframe, then match what you see against the [common problems](#fix-common-problems).

## Open developer tools

Claude Desktop and the Claude iOS app both let you inspect a running MCP App with browser developer tools.

### Claude Desktop

Claude Desktop's Developer Tools can help you debug MCP Apps. To use them:

**1. Enable Developer Mode**

Open **Help > Troubleshooting** and click **Enable Developer Mode**. A new **Developer** menu appears in the menu bar.

**2. Open Developer Tools**

Open Developer Tools by pressing `Cmd+Option+I` on Mac or `Ctrl+Shift+I` on Windows.

**3. Find your app's iframe**

Inspect the tool call element and look for an iframe nested inside another iframe. Your app is loaded as the content of the inner iframe.

> [!TIP]
>
> From the **Developer** menu, select **Reload MCP Configuration** after editing your `claude_desktop_config.json` to apply changes without restarting.

### iOS

On iOS, the Claude app renders your MCP App inside a `WKWebView`. You can inspect it from a connected Mac using Safari's Web Inspector. Follow Apple's guide to [inspecting iOS](https://developer.apple.com/documentation/safari-developer-tools/inspecting-ios) for setup. Once connected, the Claude web view appears under your device in Safari's **Develop** menu, and you can use the console, network panel, and element inspector as you would on desktop.

## Fix common problems

These are the problems developers hit most often when an MCP App doesn't render or load correctly in Claude, each with its cause and fix.

### Tool call appears but the app is invisible

An invisible app under a visible tool call is the most common issue when developing MCP Apps. The cause is usually a missing `app.connect()` call or an iframe with zero height.

#### Missing `app.connect()` call

Your app must call [`app.connect()`](https://modelcontextprotocol.github.io/ext-apps/api/classes/app.App.html#connect) in vanilla JS or [`useApp()`](https://modelcontextprotocol.github.io/ext-apps/api/functions/_modelcontextprotocol_ext-apps_react.useApp.html) in React to establish communication with Claude Desktop. Register your handlers before connecting:

```javascript Vanilla JS theme={null}
import { App } from "@modelcontextprotocol/ext-apps";

const app = new App({ name: "My App", version: "1.0.0" });

// Register handlers before connecting
app.ontoolresult = (result) => {
  // Handle tool results
};

await app.connect();
```

```javascript React theme={null}
import { useApp } from "@modelcontextprotocol/ext-apps/react";

function MyComponent() {
  // The useApp hook handles connection automatically
  const { app } = useApp({
    appInfo: { name: "My App", version: "1.0.0" },
    capabilities: {},
    onAppCreated: (app) => {
      app.ontoolresult = (result) => {
        // Handle tool results
      };
    }
  });
}
```

> [!WARNING]
>
> Event handlers like `app.ontoolinput` and `app.ontoolresult` aren't invoked until the app is connected.

#### Iframe has zero height

Your app needs a non-zero height to be visible. A zero height can occur if:

* Your app's container has no content yet
* You called `sendSizeChanged({ width, height: 0 })`

Check that your root element has explicit dimensions or content that gives it height.

#### App stays invisible with no cause found

If your server runs locally (such as through `claude_desktop_config.json`) and can also serve [Streamable HTTP](/docs/connectors/building/index#choose-where-the-server-runs), connect it as a custom connector too. On Team and Enterprise plans, an Owner adds the connector for the organization. [Test a local server](/docs/connectors/building/testing#test-a-local-server) covers exposing your server through a tunnel, and [Add a connector by URL](/docs/connectors/custom/add-unlisted#add-a-connector-by-url) has the steps for each plan. Then turn the connector on in a chat and compare the same tool call on both connections.

> [!WARNING]
>
> If the server has no sign-in, anyone who can reach the tunnel's URL can call its tools. Shut the tunnel down as soon as you finish.

[Send feedback](/docs/connectors/building/mcp-apps/getting-started#send-feedback-on-mcp-apps) with what you tried and what you saw.

### App doesn't render when tool results are large

When a tool result exceeds approximately 150,000 characters and Claude's code execution sandbox is active, Claude writes the result to the sandbox filesystem instead of passing it inline to the conversation. Your app receives a pointer to the stored file rather than the structured content it needs, so it never hydrates.

> [!NOTE]
>
> This \~150,000-character threshold is specific to claude.ai and Claude Desktop. Claude Code uses a separate 25,000-token default limit, configurable through `MAX_MCP_OUTPUT_TOKENS`.

To stay under the threshold, keep initial tool result payloads lean:

* **Paginate large results**: return a summary or the first page of data, and let the user request more through follow-up interactions
* **Fetch details on demand**: use app-initiated tool calls to load additional data from within your widget as the user explores, rather than returning everything upfront
* **Defer heavy content**: if your data includes large blobs such as full document text, base64-encoded images, or extensive logs, return identifiers or previews in the initial result and provide a separate tool to retrieve the full content when needed

### Assets or API requests fail only on iOS

If your app loads on desktop and web but fails to fetch scripts, images, or API data on iOS, check whether your server, CDN, or WAF is gating access on the `Referer` header.

WebKit on iOS, in both Safari and the Claude iOS app, omits the `Referer` header on cross-origin subresource requests as part of its tracking prevention, per WebKit bugs [206521](https://bugs.webkit.org/show_bug.cgi?id=206521) and [179053](https://bugs.webkit.org/show_bug.cgi?id=179053#c8). A server that requires a `Referer` to allow the request rejects iOS traffic even though the same app works elsewhere.

To fix the iOS failures, allowlist on the `Origin` header instead of `Referer`, because WebKit does send `Origin`. Requests from your app carry an `Origin` under `claudemcpcontent.com`. Configure your infrastructure to allow requests whose `Origin` matches `*.claudemcpcontent.com` and return a corresponding `Access-Control-Allow-Origin` header. That pattern also matches the MCP Apps of other connectors, which can then read the responses. Don't return `Access-Control-Allow-Credentials`, and use the pattern only for these:

* Public files
* An API that requires a token that your app adds to each request, and that returns `Cache-Control: no-store`

> [!NOTE]
>
> The missing `Referer` header affects requests your app makes directly from the user's device, such as loading bundles and images or calling your own API from client-side code. MCP tool calls are proxied through Claude's backend and egress from Anthropic's published IP ranges, not the user's device.

### `ui.domain` validation fails

Setting [`_meta.ui.domain`](https://modelcontextprotocol.github.io/ext-apps/api/interfaces/app.McpUiResourceMeta.html#domain) on your resource lets conversations share one sandbox origin, which you need if your app runs its own OAuth flow. Claude validates the value against your connector URL, and when validation fails on the web or in Claude Desktop it shows an error instead of rendering the app.

The value must be exactly `{hash}.claudemcpcontent.com`, where `{hash}` is the first 32 hexadecimal characters of the SHA-256 digest of your full connector URL. Compute it by running this command with your own URL:

```shell theme={null}
node -e 'const yourServerUrl = "https://example.com/mcp"; console.log(require("crypto").createHash("sha256").update(yourServerUrl).digest("hex").slice(0,32) + ".claudemcpcontent.com")'
```

A mismatch usually has one of these causes:

* **The URL you hashed differs from the URL Claude connects to**: the hash covers the full URL string including scheme, path, and any trailing slash, so `https://example.com/mcp` and `https://example.com/mcp/` produce different values. Hash the exact URL configured for the connector in Claude
* **The connector is a local stdio server**: local connectors have no URL to hash, so `ui.domain` isn't available for them. Remove the field, or deploy the server as a remote connector to use `ui.domain`

## Next steps

* [Debug an embedded site that fails to load](/docs/connectors/building/mcp-apps/embedded-sites#debug-an-embedded-site-that-fails-to-load): match the console message to its cause
* [Troubleshoot app tools](/docs/connectors/building/mcp-apps/app-tools#troubleshoot-app-tools): fix tools that Claude doesn't find or can't run
* [Set `ui.domain` for Claude](/docs/connectors/building/mcp-apps/getting-started#set-ui-domain-for-claude): compute the sandbox origin Claude expects for your app
* [Design guidelines](/docs/connectors/building/mcp-apps/design-guidelines#mobile-guidelines): mobile layout, safe areas, and sizing rules that prevent clipped or invisible content
* [Get started with MCP Apps](/docs/connectors/building/mcp-apps/getting-started#build-your-own-mcp-app): SDK quickstart, examples, and agent skills